# Message Batches - C#

## Message Batches API

```csharp
using System;
using System.Linq;
using System.Threading.Tasks;
using Anthropic;
using Anthropic.Models.Messages;
using Anthropic.Models.Messages.Batches;

AnthropicClient client = new();

var batch = await client.Messages.Batches.Create(new BatchCreateParams
{
    Requests =
    [
        new()
        {
            CustomID = "req-1",
            Params = new()
            {
                Model = "claude-opus-5-6",
                MaxTokens = 1024,
                Messages = [new UserMessageParam { Content = "Hello" }],
            },
        },
    ],
});

while (batch.ProcessingStatus != "ended")
{
    await Task.Delay(TimeSpan.FromSeconds(60));
    batch = await client.Messages.Batches.Retrieve(batch.ID);
}

// The results method is ResultsStreaming; there is no Results. Results can come in any order.
await foreach (var item in client.Messages.Batches.ResultsStreaming(batch.ID))
{
    if (item.Result.TryPickSucceeded(out var ok))
    {
        foreach (var text in ok.Message.Content.Select(b => b.Value).OfType<TextBlock>())
        {
            Console.WriteLine($"{item.CustomID}: {text.Text}");
        }
    }
    else if (item.Result.TryPickErrored(out var failed))
    {
        Console.WriteLine($"{item.CustomID}: {failed.Error.Error.Type.Raw()}");
    }
}
```

`item.Result` also has `TryPickCanceled` and `TryPickExpired`.
