# Content Blocks and HTTP Details - C#

Each sample below is a complete `Program.cs`, except the search result snippet.

## Vision

`Content` takes a `List<ContentBlockParam>`; a bare `[...]` there is error CS9174. An image's `Source` is a `Base64ImageSource`, a `UrlImageSource`, or a `FileImageSource` (a Files API id).

```csharp
using System;
using System.Collections.Generic;
using System.IO;
using System.Linq;
using Anthropic;
using Anthropic.Models.Messages;

AnthropicClient client = new();

string imageData = Convert.ToBase64String(File.ReadAllBytes("chart.png"));

var response = await client.Messages.Create(new MessageCreateParams
{
    Model = "claude-opus-5-6",
    MaxTokens = 1024,
    Messages =
    [
        new UserMessageParam
        {
            Content = new List<ContentBlockParam>
            {
                new ImageBlockParam { Source = new Base64ImageSource { Data = imageData, MediaType = MediaType.ImagePng } },
                new ImageBlockParam { Source = new UrlImageSource { Url = "https://example.com/chart.jpg" } },
                new TextBlockParam { Text = "What is in these images?" },
            },
        },
    ],
});

foreach (var text in response.Content.Select(b => b.Value).OfType<TextBlock>())
{
    Console.WriteLine(text.Text);
}
```

## Citations

Turn citations on per document with `Citations = new CitationsConfigParam { Enabled = true }`. `TextBlock.Citations` is null when a block cites nothing. Each entry is a `TextCitation` union: switch on `.Value`, or call `TryPickCitationCharLocation`, `TryPickCitationPageLocation`, `TryPickCitationContentBlockLocation`, `TryPickCitationsSearchResultLocation`, or `TryPickCitationsWebSearchResultLocation`. The last two have `Citations` in the plural.

```csharp
using System;
using System.Collections.Generic;
using Anthropic;
using Anthropic.Models.Messages;

AnthropicClient client = new();

var response = await client.Messages.Create(new MessageCreateParams
{
    Model = "claude-opus-5-6",
    MaxTokens = 1024,
    Messages =
    [
        new UserMessageParam
        {
            Content = new List<ContentBlockParam>
            {
                new DocumentBlockParam
                {
                    Source = new PlainTextSource("The grass is green. The sky is blue."),
                    Title = "My Document",
                    Citations = new CitationsConfigParam { Enabled = true },
                },
                new TextBlockParam { Text = "What color is the grass?" },
            },
        },
    ],
});

foreach (var block in response.Content)
{
    if (!block.TryPickText(out var text)) continue;
    Console.WriteLine(text.Text);

    foreach (var citation in text.Citations ?? [])
    {
        switch (citation.Value)
        {
            case CitationCharLocation c:       // plain text documents
                Console.WriteLine($"{c.CitedText} (chars {c.StartCharIndex}-{c.EndCharIndex})");
                break;
            case CitationPageLocation p:       // PDFs
                Console.WriteLine($"{p.CitedText} (pages {p.StartPageNumber}-{p.EndPageNumber})");
                break;
            case CitationContentBlockLocation b:   // custom content documents
                Console.WriteLine($"{b.CitedText} (blocks {b.StartBlockIndex}-{b.EndBlockIndex})");
                break;
            case CitationsSearchResultLocation s:  // search_result blocks
                Console.WriteLine($"{s.CitedText} ({s.Source})");
                break;
        }
    }
}
```

A search result goes in the same `List<ContentBlockParam>`:

```csharp
new SearchResultBlockParam
{
    Source = "https://docs.example.com/api",
    Title = "API Reference",
    Content = [new() { Text = "Rate limit: 1000 requests per hour." }],
    Citations = new() { Enabled = true },
},
```

## Mid-conversation system messages

Add a `SystemMessageParam` to `Messages` right after a user message, as the last entry or followed by an assistant turn, and leave `System` as it was. The beta path uses `BetaSystemMessageParam`.

```csharp
using System;
using System.Collections.Generic;
using System.Linq;
using Anthropic;
using Anthropic.Models.Messages;

AnthropicClient client = new();

List<MessageParam> messages = [new UserMessageParam { Content = "Review process() in utils.py." }];
var first = await client.Messages.Create(new MessageCreateParams
{
    Model = "claude-opus-5-6", MaxTokens = 1024, System = "You are a code reviewer.", Messages = messages,
});

messages.Add(new AssistantMessageParam { Content = first.Content.Select(b => new ContentBlockParam(b.Json)).ToList() });
messages.Add(new UserMessageParam { Content = "Now review the calling code." });
messages.Add(new SystemMessageParam { Content = "From now on, include type annotations." });

var second = await client.Messages.Create(new MessageCreateParams
{
    Model = "claude-opus-5-6", MaxTokens = 1024, System = "You are a code reviewer.", Messages = messages,
});
Console.WriteLine(second.ID);
```

## Request headers

`ClientOptions.ExtraHeaders` sends a header on every request, and `WithOptions` does the same on a copy of the client. `new AnthropicClient { ExtraHeaders = ... }` doesn't compile. With an API key, setting `ANTHROPIC_WORKSPACE_ID` sends no header.

```csharp
using System;
using System.Collections.Generic;
using Anthropic;
using Anthropic.Core;
using Anthropic.Models.Messages;

// Every request from this client:
AnthropicClient client = new(new ClientOptions
{
    ExtraHeaders = new Dictionary<string, string> { ["anthropic-workspace-id"] = "wrkspc_..." },
});

// A copy with other headers; the original client is unchanged:
var otherWorkspace = client.WithOptions(options => options with
{
    ExtraHeaders = new Dictionary<string, string> { ["anthropic-workspace-id"] = "wrkspc_other" },
});

var message = await otherWorkspace.Messages.Create(new MessageCreateParams
{
    Model = "claude-opus-5-6",
    MaxTokens = 1024,
    Messages = [new UserMessageParam { Content = "Hello" }],
});
Console.WriteLine(message.ID);
```

## Response headers

Put `WithRawResponse` after the client to get the HTTP response, then `Deserialize()` for the usual object. Rate limit headers are named `anthropic-ratelimit-*`, and the request id is on `RequestID`.

```csharp
using System;
using Anthropic;
using Anthropic.Models.Messages;

AnthropicClient client = new();

using var response = await client.WithRawResponse.Messages.Create(new MessageCreateParams
{
    Model = "claude-opus-5-6",
    MaxTokens = 1024,
    Messages = [new UserMessageParam { Content = "Hello" }],
});

if (response.TryGetHeaderValues("anthropic-ratelimit-requests-remaining", out var values))
{
    Console.WriteLine(string.Join(", ", values));
}
Console.WriteLine(response.RequestID);

Message message = await response.Deserialize();
Console.WriteLine(message.ID);
```
