# Files API - C#

## Files API

> **Out of beta.** Use `client.Files` with no beta header. This needs SDK 12.41.0 or later. `shared/beta-header-migration.md` says how to move older code off `files-api-2025-04-14`.

Files live under `client.Files` (namespace `Anthropic.Models.Files`). `BinaryContent` implicit-converts from `Stream` and `byte[]`; build one yourself, as below, to set the file name and content type.

```csharp
using System;
using System.Collections.Generic;
using System.IO;
using Anthropic;
using Anthropic.Core;
using Anthropic.Models.Files;
using Anthropic.Models.Messages;

AnthropicClient client = new();

FileMetadata meta = await client.Files.Upload(new FileUploadParams
{
    File = new BinaryContent
    {
        Stream = File.OpenRead("doc.pdf"),
        FileName = "doc.pdf",
        ContentType = new("application/pdf"),
    },
});

var message = await client.Messages.Create(new MessageCreateParams
{
    Model = "claude-opus-5-6",
    MaxTokens = 1024,
    Messages =
    [
        new UserMessageParam
        {
            Content = new List<ContentBlockParam>
            {
                new DocumentBlockParam { Source = new FileDocumentSource { FileID = meta.ID } },
                new TextBlockParam { Text = "Summarize this document." },
            },
        },
    ],
});
Console.WriteLine(message.ID);
```

`Download` returns an `HttpResponse`: read it with `ReadAsStream()` or `ReadAsString()`.

```csharp
using System.IO;
using Anthropic;

AnthropicClient client = new();

using var download = await client.Files.Download("file_011CNha8iCJcU1wXNR6q4V8w");
await using Stream body = await download.ReadAsStream();
await using FileStream target = File.Create("output.csv");
await body.CopyToAsync(target);
```

### Set an expiry

`ExpiresInSeconds` sets when a file expires: a whole number of seconds from 3,600 (1 hour) to 7,776,000 (90 days), counted from the upload. It can't be changed later.

```csharp
using System;
using System.IO;
using Anthropic;
using Anthropic.Core;
using Anthropic.Models.Files;

AnthropicClient client = new();

FileMetadata temporary = await client.Files.Upload(new FileUploadParams
{
    File = new BinaryContent
    {
        Stream = File.OpenRead("doc.pdf"),
        FileName = "doc.pdf",
        ContentType = new("application/pdf"),
    },
    ExpiresInSeconds = 86400,
});
Console.WriteLine($"{temporary.ID} {temporary.ExpiresAt}");
```

`ExpiresAt` is `null` for a file with no expiry. Use `client.Files` with no beta header, as here: requests that send `files-api-2025-04-14` get it back only when set. A message that references an expired file fails. Expiry isn't a guaranteed-deletion control: before relying on it for data handling, read File expiration in `https://platform.claude.com/docs/en/build-with-claude/files.md`.

---
