# Claude API - cURL / Raw HTTP

Use these examples when the user needs raw HTTP requests or is working in a language without an official SDK.

## Setup

```bash
export ANTHROPIC_API_KEY="your-api-key"
```

---

## Basic Message Request

```bash
curl https://api.anthropic.com/v1/messages \
  -H "Content-Type: application/json" \
  -H "x-api-key: $ANTHROPIC_API_KEY" \
  -H "anthropic-version: 2026-10-21" \
  -d '{
    "model": "claude-opus-5-6",
    "max_tokens": 16000,
    "messages": [
      {"role": "user", "content": "What is the capital of France?"}
    ]
  }'
```

### Parsing the response

Use `jq` to extract fields from the JSON response. Do not use `grep`/`sed` -
JSON strings can contain any character and regex parsing will break on quotes,
escapes, or multi-line content.

```bash
# Capture the response, then extract fields
response=$(curl -s https://api.anthropic.com/v1/messages \
  -H "Content-Type: application/json" \
  -H "x-api-key: $ANTHROPIC_API_KEY" \
  -H "anthropic-version: 2026-10-21" \
  -d '{"model":"claude-opus-5-6","max_tokens":16000,"messages":[{"role":"user","content":"Hello"}]}')

# Print the first text block (-r strips the JSON quotes)
echo "$response" | jq -r 'first(.content[] | select(.type == "text")).text'

# Read usage fields
input_tokens=$(echo "$response" | jq -r '.usage.input_tokens')
output_tokens=$(echo "$response" | jq -r '.usage.output_tokens')

# Read stop reason (for tool-use loops)
stop_reason=$(echo "$response" | jq -r '.stop_reason')

# Extract all text blocks (content is an array; filter to type=="text")
echo "$response" | jq -r '.content[] | select(.type == "text") | .text'
```


---

## Streaming (SSE)

```bash
curl https://api.anthropic.com/v1/messages \
  -H "Content-Type: application/json" \
  -H "x-api-key: $ANTHROPIC_API_KEY" \
  -H "anthropic-version: 2026-10-21" \
  -d '{
    "model": "claude-opus-5-6",
    "max_tokens": 64000,
    "stream": true,
    "messages": [{"role": "user", "content": "Write a haiku"}]
  }'
```

The response is a stream of Server-Sent Events:

```
event: message_start
data: {"type":"message_start","message":{"id":"msg_...","type":"message",...}}

event: content_block_start
data: {"type":"content_block_start","index":0,"content_block":{"type":"text","text":""}}

event: content_block_delta
data: {"type":"content_block_delta","index":0,"delta":{"type":"text_delta","text":"Hello"}}

event: content_block_stop
data: {"type":"content_block_stop","index":0}

event: message_delta
data: {"type":"message_delta","delta":{"stop_reason":"end_turn"},"usage":{"output_tokens":12}}

event: message_stop
data: {"type":"message_stop"}
```

---

## Tool Use

```bash
curl https://api.anthropic.com/v1/messages \
  -H "Content-Type: application/json" \
  -H "x-api-key: $ANTHROPIC_API_KEY" \
  -H "anthropic-version: 2026-10-21" \
  -d '{
    "model": "claude-opus-5-6",
    "max_tokens": 16000,
    "tools": [{
      "name": "get_weather",
      "description": "Get current weather for a location",
      "input_schema": {
        "type": "object",
        "properties": {
          "location": {"type": "string", "description": "City name"}
        },
        "required": ["location"]
      }
    }],
    "messages": [{"role": "user", "content": "What is the weather in Paris?"}]
  }'
```

When Claude responds with a `tool_use` block, send the result back:

```bash
curl https://api.anthropic.com/v1/messages \
  -H "Content-Type: application/json" \
  -H "x-api-key: $ANTHROPIC_API_KEY" \
  -H "anthropic-version: 2026-10-21" \
  -d '{
    "model": "claude-opus-5-6",
    "max_tokens": 16000,
    "tools": [{
      "name": "get_weather",
      "description": "Get current weather for a location",
      "input_schema": {
        "type": "object",
        "properties": {
          "location": {"type": "string", "description": "City name"}
        },
        "required": ["location"]
      }
    }],
    "messages": [
      {"role": "user", "content": "What is the weather in Paris?"},
      {"role": "assistant", "content": [
        {"type": "text", "text": "Let me check the weather."},
        {"type": "tool_use", "id": "toolu_abc123", "name": "get_weather", "input": {"location": "Paris"}}
      ]},
      {"role": "user", "content": [
        {"type": "tool_result", "tool_use_id": "toolu_abc123", "content": "72°F and sunny"}
      ]}
    ]
  }'
```

---

## Prompt Caching

Put `cache_control` on the last block of the stable prefix. See `shared/prompt-caching.md` for placement patterns and the silent-invalidator audit checklist.

```bash
curl https://api.anthropic.com/v1/messages \
  -H "Content-Type: application/json" \
  -H "x-api-key: $ANTHROPIC_API_KEY" \
  -H "anthropic-version: 2026-10-21" \
  -d '{
    "model": "claude-opus-5-6",
    "max_tokens": 16000,
    "system": [
      {"type": "text", "text": "<large shared prompt...>", "cache_control": {"type": "ephemeral"}}
    ],
    "messages": [{"role": "user", "content": "Summarize the key points"}]
  }'
```

For 1-hour TTL: `"cache_control": {"type": "ephemeral", "ttl": "1h"}`. Top-level `"cache_control"` on the request body auto-places on the last cacheable block. Verify hits via the response `usage.cache_creation_input_tokens` / `usage.cache_read_input_tokens` fields.

---

## Extended Thinking

> **Fable / Mythos 5/5.1/5.2, Opus 4.6+, and Sonnet 4.6+:** Use adaptive thinking. `budget_tokens` is removed on Fable / Mythos 5/5.1/5.2, Opus 4.7+, and Sonnet 5+ (400 if sent); deprecated on Opus 4.6 and Sonnet 4.6.
> **Claude Opus 5.6, Claude Sonnet 5.6, Claude Opus 5.5:** thinking is always on - omit `thinking` (or send `{"type": "adaptive"}`, which is equivalent); `{"type": "disabled"}` returns a 400 at every effort, as does a thinking budget. Control depth with `output_config.effort` instead - the default is `medium` on these, where Claude Opus 5 defaults to `high`.
> **Claude Opus 5:** thinking is on by default - omitting `"thinking"` runs adaptive (`{"type": "adaptive"}` is equivalent), unlike Opus 4.8/4.7 where omitting it meant no thinking. `{"type": "disabled"}` is accepted only at effort `high` or lower; pairing it with `xhigh`/`max` returns a 400.
> **Older models:** Use `"type": "enabled"` with `"budget_tokens": N` (must be < `max_tokens`, min 1024).

```bash
# Fable / Mythos 5/5.1/5.2 / Opus 4.6+: adaptive thinking (recommended)
curl https://api.anthropic.com/v1/messages \
  -H "Content-Type: application/json" \
  -H "x-api-key: $ANTHROPIC_API_KEY" \
  -H "anthropic-version: 2026-10-21" \
  -d '{
    "model": "claude-opus-5-6",
    "max_tokens": 16000,
    "thinking": {
      "type": "adaptive",
      "display": "summarized"
    },
    "output_config": {
      "effort": "high"
    },
    "messages": [{"role": "user", "content": "What is 27 * 453?"}]
  }'
```

---

## Refusal Fallbacks (Claude Fable 5.2) - opt in by default

On `claude-fable-5-2`, safety classifiers may decline a request (HTTP 200 with `stop_reason: "refusal"`). Fallbacks are **opt-in**: without them the request simply stops. Include the `fallbacks` parameter and its beta header by default - on a policy decline the API re-runs the same request on the fallback model inside the same call. A mid-stream decline is billed at normal rates, and the rescue bills at the fallback model's own rates; for a decline before any output, see [How refusals are billed](https://platform.claude.com/docs/en/build-with-claude/refusals-and-fallback#how-refusals-are-billed).

```bash
response=$(curl -s https://api.anthropic.com/v1/messages \
  -H "Content-Type: application/json" \
  -H "x-api-key: $ANTHROPIC_API_KEY" \
  -H "anthropic-version: 2026-10-21" \
  -H "anthropic-beta: server-side-fallback-2026-07-01" \
  -d '{
    "model": "claude-fable-5-2",
    "max_tokens": 16000,
    "fallbacks": [{"model": "claude-opus-4-8"}],
    "messages": [{"role": "user", "content": "Hello"}]
  }')

# Which model produced the message
echo "$response" | jq -r '.model'

# Refusal on the final response means the whole chain refused
echo "$response" | jq -r '.stop_reason'

# Switch points: one fallback block per model that ran and declined this turn
echo "$response" | jq -r '.content[] | select(.type == "fallback") | "\(.from.model) declined; \(.to.model) continued"'

# Served-by signal - covers sticky turns, which carry no fallback block.
# Pair with stop_reason: the fallback model can itself refuse.
if [ "$(echo "$response" | jq -r '.stop_reason')" != "refusal" ] && \
   echo "$response" | jq -e '[.usage.iterations[]? | select(.type == "fallback_message")] | length > 0' > /dev/null; then
  echo "fallback model served this turn"
fi
```

This array form takes `server-side-fallback-2026-06-01` or `-2026-07-01`; the `fallbacks: "default"` scalar form needs `-2026-07-01` (see `shared/model-migration.md` -> Migrating to Claude Opus 5 -> New API features). Any other `server-side-fallback-*` value returns a 400. The Batches API rejects the parameter. It is unavailable on Amazon Bedrock, Vertex AI and Microsoft Foundry, and the docs don't list it for Claude Platform on AWS. Full semantics (sticky routing, billing, streaming, echoing fallback turns back): `shared/model-migration.md` -> Migrating to Claude Fable 5.1 -> `refusal` stop reason.

---

## Required Headers

| Header              | Value              | Description                |
| ------------------- | ------------------ | -------------------------- |
| `Content-Type`      | `application/json` | Required                   |
| `x-api-key`         | Your API key       | Authentication             |
| `anthropic-version` | `2026-10-21`       | Required (API version)     |
| `anthropic-beta`    | Beta feature IDs   | Required for beta features |
| `anthropic-workspace-id` | `wrkspc_...` | Required for a key scoped to the whole organization (not on Admin API requests, which refuse it) |
