# Managed Agents - cURL / Raw HTTP

Use these examples when the user needs raw HTTP requests or is working without an SDK.

## Setup

```bash
export ANTHROPIC_API_KEY="your-api-key"

# Common headers
HEADERS=(
  -H "Content-Type: application/json"
  -H "x-api-key: $ANTHROPIC_API_KEY"
  -H "anthropic-version: 2026-10-21"
  -H "anthropic-beta: managed-agents-2026-04-01"
)
```

---

## Create an Environment

```bash
curl -X POST https://api.anthropic.com/v1/environments \
  "${HEADERS[@]}" \
  -d '{
    "name": "my-dev-env",
    "config": {
      "type": "cloud",
      "networking": { "type": "limited", "allow_package_managers": true, "allow_mcp_servers": true }
    }
  }'
```

### Allowing specific hosts

```bash
curl -X POST https://api.anthropic.com/v1/environments \
  "${HEADERS[@]}" \
  -d '{
    "name": "restricted-env",
    "config": {
      "type": "cloud",
      "networking": {
        "type": "limited",
        "allow_package_managers": true,
        "allow_mcp_servers": true,
        "allowed_hosts": ["api.example.com"]
      }
    }
  }'
```

---

## Create an Agent (required first step)

> Warning: **A session needs an agent that already exists.** Under `managed-agents-2026-04-01`, `model`/`system`/`tools` are top-level fields on `POST /v1/agents`; a session can override them for that session only, with the `agent_with_overrides` form of `agent` (`shared/managed-agents-core.md` § Override agent configuration for a session). Always create the agent first - the session takes `"agent": "agent_abc123"` or `"agent": {"type": "agent", "id": "agent_abc123", "version": 1}`.

### Minimal

The examples on this page turn both web tools off. Set `enabled` to true on `web_fetch` / `web_search` only when the job as described needs the web (a general-purpose or open-ended job stays off; tell the user how to switch it on) - see `shared/managed-agents-tools.md` § Agent Toolset. They also set the `auto` permission policy, under which a call can pause for your approval - see Confirm a Paused Tool Call. When nobody is watching the run, answer `deny`; never answer `allow` to every paused call.

```bash
# 1. Create the agent
curl -X POST https://api.anthropic.com/v1/agents \
  "${HEADERS[@]}" \
  -d '{
    "name": "Coding Assistant",
    "model": "claude-opus-5-6",
    "tools": [
      {
        "type": "agent_toolset_20260401",
        "default_config": { "permission_policy": { "type": "auto" } },
        "configs": [
          { "name": "web_fetch", "enabled": false },
          { "name": "web_search", "enabled": false }
        ]
      }
    ]
  }'
# -> { "id": "agent_abc123", ... }

# 2. Start a session
curl -X POST https://api.anthropic.com/v1/sessions \
  "${HEADERS[@]}" \
  -d '{
    "agent": { "type": "agent", "id": "agent_abc123", "version": 1 },
    "environment_id": "env_abc123",
    "async_tools": { "type": "enabled" }
  }'
# -> { "id": "sesn_abc123", ... }
# Trace: https://platform.claude.com/workspaces/default/agents/sessions/sesn_abc123  (swap 'default' for your workspace ID if the API key is not in the Default workspace)
```

### With system prompt, custom tools, and GitHub repo

```bash
# 1. Create the agent
curl -X POST https://api.anthropic.com/v1/agents \
  "${HEADERS[@]}" \
  -d '{
    "name": "Code Reviewer",
    "model": "claude-opus-5-6",
    "system": "You are a senior code reviewer. Be thorough and constructive.",
    "tools": [
      {
        "type": "agent_toolset_20260401",
        "default_config": { "permission_policy": { "type": "auto" } },
        "configs": [
          { "name": "web_fetch", "enabled": false },
          { "name": "web_search", "enabled": false }
        ]
      },
      {
        "type": "custom",
        "name": "run_linter",
        "description": "Run the project linter on a file",
        "input_schema": {
          "type": "object",
          "properties": {
            "file_path": { "type": "string", "description": "Path to lint" }
          },
          "required": ["file_path"]
        },
        "permission_policy": { "type": "auto" }
      }
    ]
  }'

# 2. Start a session with the repo mounted
curl -X POST https://api.anthropic.com/v1/sessions \
  "${HEADERS[@]}" \
  -d '{
    "agent": { "type": "agent", "id": "agent_abc123", "version": 1 },
    "environment_id": "env_abc123",
    "async_tools": { "type": "enabled" },
    "title": "Code review session",
    "resources": [
      {
        "type": "github_repository",
        "url": "https://github.com/owner/repo",
        "mount_path": "/workspace/repo",
        "authorization_token": "ghp_...",
        "checkout": { "type": "branch", "name": "feature-branch" }
      }
    ]
  }'
```

### With a session budget

```bash
# Create a session with a hard $25.00 spend cap (list-priced; USD only; create-only).
# amount is in minor units (cents) as an integer string: "2500" = $25.00
curl -X POST https://api.anthropic.com/v1/sessions \
  "${HEADERS[@]}" \
  -d '{
    "agent": { "type": "agent", "id": "agent_abc123" },
    "environment_id": "env_abc123",
    "async_tools": { "type": "enabled" },
    "budget": {
      "type": "limit",
      "max_list_cost": { "amount": "2500", "currency": "USD" }
    }
  }'

# Change the cap - higher or lower, but it must exceed the consumed list cost.
# An accepted update resumes work paused at budget_reached
curl -X POST https://api.anthropic.com/v1/sessions/$SESSION_ID \
  "${HEADERS[@]}" \
  -d '{ "budget": { "type": "limit", "max_list_cost": { "amount": "4000", "currency": "USD" } } }'

# Remove the cap entirely - one-way; a removed budget can never be re-added
curl -X POST https://api.anthropic.com/v1/sessions/$SESSION_ID \
  "${HEADERS[@]}" \
  -d '{ "budget": null }'
```

See `shared/managed-agents-core.md` § Session budgets for list-cost composition, the settle-event allowlist at the cap, and multiagent semantics.

---

## Send a User Message

```bash
curl -X POST https://api.anthropic.com/v1/sessions/$SESSION_ID/events \
  "${HEADERS[@]}" \
  -d '{
    "events": [
      {
        "type": "user.message",
        "content": [{ "type": "text", "text": "Review the auth module for security issues" }]
      }
    ]
  }'
```

---

## Stream Events (SSE)

```bash
curl -N https://api.anthropic.com/v1/sessions/$SESSION_ID/events/stream \
  "${HEADERS[@]}"
```

Response format:

```
event: session.status_running
data: {"type":"session.status_running","id":"sevt_...","processed_at":"..."}

event: agent.message
data: {"type":"agent.message","id":"sevt_...","content":[{"type":"text","text":"I'll review..."}],"processed_at":"..."}

event: session.status_idle
data: {"type":"session.status_idle","id":"sevt_...","stop_reason":{"type":"end_turn"},"processed_at":"..."}
```

On `requires_action` the agent is not finished: the session is waiting on you - see Confirm a Paused Tool Call and Provide Custom Tool Result below.

---

## Poll Events

```bash
# Get all events
curl https://api.anthropic.com/v1/sessions/$SESSION_ID/events \
  "${HEADERS[@]}"

# Paginated - get next page of events
curl "https://api.anthropic.com/v1/sessions/$SESSION_ID/events?page=page_abc123" \
  "${HEADERS[@]}"
```

---

## Provide Custom Tool Result

When the agent calls a custom tool and the call is allowed (`shared/managed-agents-tools.md` § Custom Tools), run the tool and send the result back:

```bash
curl -X POST https://api.anthropic.com/v1/sessions/$SESSION_ID/events \
  "${HEADERS[@]}" \
  -d '{
    "events": [
      {
        "type": "user.custom_tool_result",
        "custom_tool_use_id": "sevt_abc123",
        "content": [{ "type": "text", "text": "No linting errors found." }]
      }
    ]
  }'
```

---

## Confirm a Paused Tool Call

An `agent.tool_use` / `agent.mcp_tool_use` / `agent.custom_tool_use` event with `"evaluated_permission": "ask"` (`always_ask`, or `auto` with no determination) waits until you answer it. Send that event's `id` as `tool_use_id`, with `result` `allow` or `deny`. Ask a person or apply your own rule; deny when unattended. A custom tool's call that you allow is still yours to run (`shared/managed-agents-tools.md` § Custom Tools):

```bash
curl -X POST https://api.anthropic.com/v1/sessions/$SESSION_ID/events \
  "${HEADERS[@]}" \
  -d '{
    "events": [
      {
        "type": "user.tool_confirmation",
        "tool_use_id": "sevt_abc123",
        "result": "deny"
      }
    ]
  }'
```

---

## Interrupt a Running Session

```bash
curl -X POST https://api.anthropic.com/v1/sessions/$SESSION_ID/events \
  "${HEADERS[@]}" \
  -d '{
    "events": [
      {
        "type": "user.interrupt"
      }
    ]
  }'
```

---

## Get Session Details

```bash
curl https://api.anthropic.com/v1/sessions/$SESSION_ID \
  "${HEADERS[@]}"
```

---

## List Sessions

```bash
curl https://api.anthropic.com/v1/sessions \
  "${HEADERS[@]}"
```

---

## Delete a Session

```bash
curl -X DELETE https://api.anthropic.com/v1/sessions/$SESSION_ID \
  "${HEADERS[@]}"
```

---

## Upload a File

```bash
curl -X POST https://api.anthropic.com/v1/files \
  -H "x-api-key: $ANTHROPIC_API_KEY" \
  -H "anthropic-version: 2026-10-21" \
  -F "file=@path/to/file.txt"
```

---

## List and Download Session Files

List files the agent wrote to `/mnt/session/outputs/` during a session, then download them.

```bash
# List files associated with a session
curl "https://api.anthropic.com/v1/files?scope_id=$SESSION_ID" \
  -H "x-api-key: $ANTHROPIC_API_KEY" \
  -H "anthropic-version: 2026-10-21" \
  -H "anthropic-beta: managed-agents-2026-04-01"

# Download a specific file
curl "https://api.anthropic.com/v1/files/$FILE_ID/content" \
  -H "x-api-key: $ANTHROPIC_API_KEY" \
  -H "anthropic-version: 2026-10-21" \
  -o downloaded_file.txt
```

---

## List Agents

```bash
curl https://api.anthropic.com/v1/agents \
  "${HEADERS[@]}"
```

---

## MCP Server Integration

```bash
# 1. Agent declares MCP server (no auth here - auth goes in a vault)
curl -X POST https://api.anthropic.com/v1/agents \
  "${HEADERS[@]}" \
  -d '{
    "name": "MCP Agent",
    "model": "claude-opus-5-6",
    "mcp_servers": [
      { "type": "url", "name": "my-tools", "url": "https://my-mcp-server.example.com/sse" }
    ],
    "tools": [
      {
        "type": "agent_toolset_20260401",
        "default_config": { "permission_policy": { "type": "auto" } },
        "configs": [
          { "name": "web_fetch", "enabled": false },
          { "name": "web_search", "enabled": false }
        ]
      },
      { "type": "mcp_toolset", "mcp_server_name": "my-tools" }
    ]
  }'

# 2. Session attaches vault containing credentials for that MCP server URL
curl -X POST https://api.anthropic.com/v1/sessions \
  "${HEADERS[@]}" \
  -d '{
    "agent": "agent_abc123",
    "environment_id": "env_abc123",
    "async_tools": { "type": "enabled" },
    "vault_ids": ["vlt_abc123"]
  }'
```

See `shared/managed-agents-tools.md` §Vaults for creating vaults and adding credentials.

---

## Tool Configuration

```bash
curl -X POST https://api.anthropic.com/v1/agents \
  "${HEADERS[@]}" \
  -d '{
    "name": "Restricted Agent",
    "model": "claude-opus-5-6",
    "tools": [
      {
        "type": "agent_toolset_20260401",
        "default_config": { "enabled": true, "permission_policy": { "type": "auto" } },
        "configs": [
          { "name": "bash", "enabled": false },
          { "name": "web_fetch", "enabled": false },
          { "name": "web_search", "enabled": false }
        ]
      }
    ]
  }'
```
