# Managed Agents - Go

> **Bindings not shown here:** This README covers the most common managed-agents flows for Go. If you need a class, method, namespace, field, or behavior that isn't shown, fetch the Go SDK repo **or the relevant docs page** from `shared/live-sources.md` rather than guess. Do not extrapolate from cURL shapes or another language's SDK.

> **Agents are persistent - create once, reference by ID.** Store the agent ID returned by `agents.New` and pass it to every subsequent `sessions.New`; do not call `agents.New` in the request path. **Recommended:** define agents and environments as version-controlled files synced with `ant apply` - see `shared/anthropic-cli.md` (its live-docs URL is in `shared/live-sources.md`). The CLI owns the control plane (create/update); your code owns the data plane (sessions with the stored ID). The examples below show in-code creation for when you must provision programmatically; in production the create call belongs in setup, not in the request path.

## Installation

```bash
go get github.com/anthropics/anthropic-sdk-go/v2
```

## Client Initialization

```go
import (
    "context"

    "github.com/anthropics/anthropic-sdk-go/v2"
    "github.com/anthropics/anthropic-sdk-go/v2/option"
)

// Default - resolves credentials from the environment:
// ANTHROPIC_API_KEY, or ANTHROPIC_AUTH_TOKEN, or an `ant auth login` profile.
// Prefer this for local dev; don't hardcode a key.
client := anthropic.NewClient()

// Explicit API key (only when you must inject a specific key)
client := anthropic.NewClient(
    option.WithAPIKey("your-api-key"),
)

ctx := context.Background()
```

---

## Create an Environment

```go
environment, err := client.Beta.Environments.New(ctx, anthropic.BetaEnvironmentNewParams{
    Name: "my-dev-env",
    Config: anthropic.BetaEnvironmentNewParamsConfigUnion{
        OfCloud: &anthropic.BetaCloudConfigParams{
            Networking: anthropic.BetaCloudConfigParamsNetworkingUnion{
                OfLimited: &anthropic.BetaLimitedNetworkParams{
                    AllowPackageManagers: anthropic.Bool(true),
                    AllowMCPServers:      anthropic.Bool(true),
                },
            },
        },
    },
})
if err != nil {
    panic(err)
}
fmt.Println(environment.ID) // env_...
```

---

## Create an Agent (required first step)

> Warning: **A session needs an agent that already exists.** `Model`/`System`/`Tools` are set on the agent object; a session can override them for that session only, with the `agent_with_overrides` form of `agent` (`shared/managed-agents-core.md` § Override agent configuration for a session). Always start with `Beta.Agents.New()` - the session takes `Agent: anthropic.BetaSessionNewParamsAgentUnion{OfString: anthropic.String(agent.ID)}` (or the typed `OfBetaManagedAgentsAgent` variant when you need a specific version; Go SDK 2.16.0 and earlier name that field `OfBetaManagedAgentsAgents`).

### Minimal

The examples on this page turn both web tools off. Set `enabled` to true on `web_fetch` / `web_search` only when the job as described needs the web (a general-purpose or open-ended job stays off; tell the user how to switch it on) - see `shared/managed-agents-tools.md` § Agent Toolset. They also set the `auto` permission policy (Go SDK 1.72.0+), under which a call can pause for your approval - the event loop under Stream Events answers it. When nobody is watching the run, answer `deny`; never answer `allow` to every paused call.

```go
// 1. Create the agent (reusable, versioned)
agent, err := client.Beta.Agents.New(ctx, anthropic.BetaAgentNewParams{
    Name: "Coding Assistant",
    Model: anthropic.BetaManagedAgentsModelConfigParams{
        ID: "claude-opus-5-6",
    },
    System: anthropic.String("You are a helpful coding assistant."),
    Tools: []anthropic.BetaAgentNewParamsToolUnion{{
        OfAgentToolset20260401: &anthropic.BetaManagedAgentsAgentToolset20260401Params{
            DefaultConfig: anthropic.BetaManagedAgentsAgentToolsetDefaultConfigParams{
                PermissionPolicy: anthropic.BetaManagedAgentsAgentToolsetDefaultConfigParamsPermissionPolicyUnion{
                    OfAuto: &anthropic.BetaManagedAgentsAutoPolicyParam{},
                },
            },
            Configs: []anthropic.BetaManagedAgentsAgentToolConfigParamsUnion{
                {OfWebFetch: &anthropic.BetaManagedAgentsWebFetchToolConfigParams{Enabled: anthropic.Bool(false)}},
                {OfWebSearch: &anthropic.BetaManagedAgentsWebSearchToolConfigParams{Enabled: anthropic.Bool(false)}},
            },
        },
    }},
})
if err != nil {
    panic(err)
}

// 2. Start a session
session, err := client.Beta.Sessions.New(ctx, anthropic.BetaSessionNewParams{
    Agent: anthropic.BetaSessionNewParamsAgentUnion{
        OfBetaManagedAgentsAgent: &anthropic.BetaManagedAgentsAgentParams{
            ID:      agent.ID,
            Version: anthropic.Int(agent.Version),
        },
    },
    EnvironmentID: environment.ID,
    Title:         anthropic.String("Quickstart session"),
    AsyncTools: anthropic.BetaManagedAgentsSessionAsyncToolsParamsUnion{
        OfEnabled: &anthropic.BetaManagedAgentsSessionAsyncToolsEnabledParams{},
    },
})
if err != nil {
    panic(err)
}
fmt.Printf("Session ID: %s, status: %s\n", session.ID, session.Status)
fmt.Printf("Trace: https://platform.claude.com/workspaces/default/agents/sessions/%s\n", session.ID) // swap 'default' for your workspace ID if the API key is not in the Default workspace
```

### Updating an Agent

An update that changes the agent creates a new version; the agent object is immutable per version.

```go
updatedAgent, err := client.Beta.Agents.Update(ctx, agent.ID, anthropic.BetaAgentUpdateParams{
    Version: anthropic.Int(agent.Version),
    System:  anthropic.String("You are a helpful coding agent. Always write tests."),
})
if err != nil {
    panic(err)
}
fmt.Printf("New version: %d\n", updatedAgent.Version)

// List all versions
iter := client.Beta.Agents.Versions.ListAutoPaging(ctx, agent.ID, anthropic.BetaAgentVersionListParams{})
for iter.Next() {
    version := iter.Current()
    fmt.Printf("Version %d: %s\n", version.Version, version.UpdatedAt.Format(time.RFC3339))
}
if err := iter.Err(); err != nil {
    panic(err)
}

// Archive the agent
_, err = client.Beta.Agents.Archive(ctx, agent.ID, anthropic.BetaAgentArchiveParams{})
if err != nil {
    panic(err)
}
```

---

## Send a User Message

```go
_, err = client.Beta.Sessions.Events.Send(ctx, session.ID, anthropic.BetaSessionEventSendParams{
    Events: []anthropic.BetaManagedAgentsEventParamsUnion{{
        OfUserMessage: &anthropic.BetaManagedAgentsUserMessageEventParams{
            Content: []anthropic.BetaManagedAgentsUserMessageEventParamsContentUnion{{
                OfText: &anthropic.BetaManagedAgentsTextBlockParam{
                    Text: "Review the auth module",
                },
            }},
        },
    }},
})
if err != nil {
    panic(err)
}
```

> Tip: **Stream-first:** Open the stream *before* sending the message. The stream only delivers events that occur after it opens. See [Steering Patterns](../../shared/managed-agents-events.md#steering-patterns).

---

## Stream Events (SSE)

```go
// Open the stream first, then send the user message
stream := client.Beta.Sessions.Events.StreamEvents(ctx, session.ID, anthropic.BetaSessionEventStreamParams{})
defer stream.Close()

if _, err := client.Beta.Sessions.Events.Send(ctx, session.ID, anthropic.BetaSessionEventSendParams{
    Events: []anthropic.BetaManagedAgentsEventParamsUnion{{
        OfUserMessage: &anthropic.BetaManagedAgentsUserMessageEventParams{
            Content: []anthropic.BetaManagedAgentsUserMessageEventParamsContentUnion{{
                OfText: &anthropic.BetaManagedAgentsTextBlockParam{
                    Text: "Summarize the repo README",
                },
            }},
        },
    }},
}); err != nil {
    panic(err)
}

events:
for stream.Next() {
    current := stream.Current()
    if current.EvaluatedPermission == anthropic.BetaManagedAgentsAgentEvaluatedPermissionAsk {
        // A tool call paused for your decision (always_ask, or auto with no determination)
        result := anthropic.BetaManagedAgentsUserToolConfirmationEventParamsResultDeny
        // you write approve(e anthropic.BetaManagedAgentsStreamSessionEventsUnion) bool: ask a person or apply your own rule; deny when unattended
        if approve(current) {
            result = anthropic.BetaManagedAgentsUserToolConfirmationEventParamsResultAllow
        }
        if _, err := client.Beta.Sessions.Events.Send(ctx, session.ID, anthropic.BetaSessionEventSendParams{
            Events: []anthropic.BetaManagedAgentsEventParamsUnion{{
                OfUserToolConfirmation: &anthropic.BetaManagedAgentsUserToolConfirmationEventParams{
                    ToolUseID: current.ID,
                    Result:    result,
                },
            }},
        }); err != nil {
            panic(err)
        }
    }
    switch event := current.AsAny().(type) {
    case anthropic.BetaManagedAgentsAgentMessageEvent:
        for _, block := range event.Content {
            fmt.Print(block.Text)
        }
    case anthropic.BetaManagedAgentsAgentToolUseEvent:
        fmt.Printf("\n[Using tool: %s]\n", event.Name)
    case anthropic.BetaManagedAgentsSessionStatusIdleEvent:
        if event.StopReason.Type != "requires_action" { // requires_action: waiting on you, keep streaming
            break events
        }
    case anthropic.BetaManagedAgentsSessionErrorEvent:
        fmt.Printf("\n[Error: %s]\n", event.Error.Message) // work can stay open, so keep streaming
    case anthropic.BetaManagedAgentsSessionStatusTerminatedEvent:
        break events
    }
}
if err := stream.Err(); err != nil {
    panic(err)
}
```

### Reconnecting and Tailing

When reconnecting mid-session, list past events first to dedupe, then tail live events. Answer paused calls as in the loop above, including an `ask` in the history that has no confirmation and no result.

```go
stream := client.Beta.Sessions.Events.StreamEvents(ctx, session.ID, anthropic.BetaSessionEventStreamParams{})
defer stream.Close()

// Stream is open and buffering. List history before tailing live.
seenEventIDs := map[string]struct{}{}
history := client.Beta.Sessions.Events.ListAutoPaging(ctx, session.ID, anthropic.BetaSessionEventListParams{})
for history.Next() {
    seenEventIDs[history.Current().ID] = struct{}{}
}
if err := history.Err(); err != nil {
    panic(err)
}

// Tail live events, skipping anything already seen
tail:
for stream.Next() {
    event := stream.Current()
    if _, seen := seenEventIDs[event.ID]; seen {
        continue
    }
    seenEventIDs[event.ID] = struct{}{}
    switch event := event.AsAny().(type) {
    case anthropic.BetaManagedAgentsAgentMessageEvent:
        for _, block := range event.Content {
            fmt.Print(block.Text)
        }
    case anthropic.BetaManagedAgentsSessionStatusIdleEvent:
        if event.StopReason.Type != "requires_action" { // requires_action: keep streaming; answer each call at its own event, as under Stream Events
            break tail
        }
    }
}
if err := stream.Err(); err != nil {
    panic(err)
}
```

---

## Run Custom Tools with the Session Tool Runner

The SDK runs allowed custom tool calls for you, sends their results and reconnects. It doesn't send confirmations or show you the agent's messages, so run it beside your event loop. Here that is `followSession`, which you write from Stream Events above. It sends the `user.message` and must reconnect until the turn is over (`shared/managed-agents-client-patterns.md` Pattern 1), because the runner stops when it returns. Keep its `ask` branch, and leave running the tool to the runner.

Use the latest SDK: an older runner can run a denied call. For its limits, and when to write the loop yourself, see `shared/managed-agents-tools.md` -> Custom Tools.

```go
runCtx, stop := context.WithCancel(ctx)
go func() {
    defer stop()
    followSession(runCtx)
}()

runner := client.Beta.Sessions.Events.NewToolRunner(runCtx, session.ID, anthropic.SessionToolRunnerOptions{
    Tools:   []anthropic.BetaTool{runTests},  // from toolrunner.NewBetaToolFromJSONSchema, named as on the agent
    MaxIdle: anthropic.Ptr(time.Duration(0)), // no idle timeout
})
defer runner.Close()
for _, err := range runner.All() {
    if err != nil && !errors.Is(err, anthropic.ErrSessionTerminated) {
        panic(err)
    }
}
```

---

## Provide Custom Tool Result

Check the event's `evaluated_permission` first: confirm an `ask` before running the tool, and never run or answer a `deny` (`shared/managed-agents-tools.md` -> Custom Tools).

```go
_, err = client.Beta.Sessions.Events.Send(ctx, session.ID, anthropic.BetaSessionEventSendParams{
    Events: []anthropic.BetaManagedAgentsEventParamsUnion{{
        OfUserCustomToolResult: &anthropic.BetaManagedAgentsUserCustomToolResultEventParams{
            CustomToolUseID: "sevt_abc123", // ID of the agent.custom_tool_use event
            Content: []anthropic.BetaManagedAgentsUserCustomToolResultEventParamsContentUnion{{
                OfText: &anthropic.BetaManagedAgentsTextBlockParam{Text: "All 42 tests passed."},
            }},
        },
    }},
})
if err != nil {
    panic(err)
}
```

---

## Poll Events

```go
// Auto-paginating iterator
iter := client.Beta.Sessions.Events.ListAutoPaging(ctx, session.ID, anthropic.BetaSessionEventListParams{})
for iter.Next() {
    event := iter.Current()
    fmt.Printf("%s: %s\n", event.Type, event.ID)
}
if err := iter.Err(); err != nil {
    panic(err)
}
```

---

## Live Previews and Webhooks

- **Live previews** (`shared/managed-agents-events.md`): the SDK assembles the deltas. Open the stream with `EventDeltas: []anthropic.BetaManagedAgentsDeltaType{"agent.message"}`, declare `var acc anthropic.BetaManagedAgentsEventAccumulator` and call `acc.Accumulate(event)` on every event. On an `event_delta`, `acc.AgentMessageText(event.EventID)` is the text so far.
- **Webhooks** (`shared/managed-agents-webhooks.md`): `event, err := client.Beta.Webhooks.Unwrap(rawBody, r.Header)` verifies the signature with `ANTHROPIC_WEBHOOK_SIGNING_KEY` and parses the event. Switch on `event.Data.Type`.

---

## Upload a File

```go
csvFile, err := os.Open("data.csv")
if err != nil {
    panic(err)
}
defer csvFile.Close()

file, err := client.Beta.Files.Upload(ctx, anthropic.BetaFileUploadParams{
    File: csvFile,
})
if err != nil {
    panic(err)
}
fmt.Printf("File ID: %s\n", file.ID)

// Mount in a session
session, err := client.Beta.Sessions.New(ctx, anthropic.BetaSessionNewParams{
    Agent: anthropic.BetaSessionNewParamsAgentUnion{
        OfString: anthropic.String(agent.ID),
    },
    EnvironmentID: environment.ID,
    AsyncTools: anthropic.BetaManagedAgentsSessionAsyncToolsParamsUnion{
        OfEnabled: &anthropic.BetaManagedAgentsSessionAsyncToolsEnabledParams{},
    },
    Resources: []anthropic.BetaSessionNewParamsResourceUnion{{
        OfFile: &anthropic.BetaManagedAgentsFileResourceParams{
            FileID:    file.ID,
            MountPath: anthropic.String("/data.csv"),
        },
    }},
})
if err != nil {
    panic(err)
}
```

### Add and Manage Resources on an Existing Session

```go
// Attach an additional file to an open session
resource, err := client.Beta.Sessions.Resources.Add(ctx, session.ID, anthropic.BetaSessionResourceAddParams{
    BetaManagedAgentsFileResourceParams: anthropic.BetaManagedAgentsFileResourceParams{
        FileID: file.ID,
    },
})
if err != nil {
    panic(err)
}
fmt.Println(resource.ID) // "sesrsc_01ABC..."

// List resources on the session
listed, err := client.Beta.Sessions.Resources.List(ctx, session.ID, anthropic.BetaSessionResourceListParams{})
if err != nil {
    panic(err)
}
for _, entry := range listed.Data {
    fmt.Println(entry.ID, entry.Type)
}

// Detach a resource
if _, err := client.Beta.Sessions.Resources.Delete(ctx, resource.ID, anthropic.BetaSessionResourceDeleteParams{
    SessionID: session.ID,
}); err != nil {
    panic(err)
}
```

---

## List and Download Session Files

```go
// The agent or the uploader chose each filename, so save by file ID.
outDir := filepath.Join("session_files", session.ID)
if err := os.MkdirAll(outDir, 0o755); err != nil {
    panic(err)
}
files := client.Beta.Files.ListAutoPaging(ctx, anthropic.BetaFileListParams{
    ScopeID: anthropic.String(session.ID),
    Betas:   []anthropic.AnthropicBeta{anthropic.AnthropicBetaManagedAgents2026_04_01},
})
for files.Next() {
    f := files.Current()
    if !f.Downloadable { // Download fails with a 400 on these
        continue
    }
    resp, err := client.Files.Download(ctx, f.ID, anthropic.FileDownloadParams{})
    if err != nil {
        panic(err)
    }
    data, err := io.ReadAll(resp.Body)
    resp.Body.Close()
    if err != nil {
        panic(err)
    }
    if err := os.WriteFile(filepath.Join(outDir, f.ID), data, 0o644); err != nil {
        panic(err)
    }
    fmt.Printf("%s %q\n", f.ID, f.Filename)
}
if err := files.Err(); err != nil {
    panic(err)
}
```

Output files can take a few seconds to be listed after the session goes idle, so retry if one is missing (`shared/managed-agents-environments.md` -> Session outputs).

---

## Session Management

```go
// List environments
environments, err := client.Beta.Environments.List(ctx, anthropic.BetaEnvironmentListParams{})
if err != nil {
    panic(err)
}

// Retrieve a specific environment
env, err := client.Beta.Environments.Get(ctx, environment.ID, anthropic.BetaEnvironmentGetParams{})
if err != nil {
    panic(err)
}

// Archive an environment (read-only, existing sessions continue)
_, err = client.Beta.Environments.Archive(ctx, environment.ID, anthropic.BetaEnvironmentArchiveParams{})
if err != nil {
    panic(err)
}

// Delete an environment (only if no sessions reference it)
_, err = client.Beta.Environments.Delete(ctx, environment.ID, anthropic.BetaEnvironmentDeleteParams{})
if err != nil {
    panic(err)
}

// Delete a session
_, err = client.Beta.Sessions.Delete(ctx, session.ID, anthropic.BetaSessionDeleteParams{})
if err != nil {
    panic(err)
}
```

---

## MCP Server Integration

```go
// Agent declares MCP server (no auth here - auth goes in a vault)
agent, err := client.Beta.Agents.New(ctx, anthropic.BetaAgentNewParams{
    Name: "GitHub Assistant",
    Model: anthropic.BetaManagedAgentsModelConfigParams{
        ID: "claude-opus-5-6",
    },
    MCPServers: []anthropic.BetaManagedAgentsURLMCPServerParams{{
        Name: "github",
        URL:  "https://api.githubcopilot.com/mcp/",
    }},
    Tools: []anthropic.BetaAgentNewParamsToolUnion{
        {
            OfAgentToolset20260401: &anthropic.BetaManagedAgentsAgentToolset20260401Params{
                DefaultConfig: anthropic.BetaManagedAgentsAgentToolsetDefaultConfigParams{
                    PermissionPolicy: anthropic.BetaManagedAgentsAgentToolsetDefaultConfigParamsPermissionPolicyUnion{
                        OfAuto: &anthropic.BetaManagedAgentsAutoPolicyParam{},
                    },
                },
                Configs: []anthropic.BetaManagedAgentsAgentToolConfigParamsUnion{
                    {OfWebFetch: &anthropic.BetaManagedAgentsWebFetchToolConfigParams{Enabled: anthropic.Bool(false)}},
                    {OfWebSearch: &anthropic.BetaManagedAgentsWebSearchToolConfigParams{Enabled: anthropic.Bool(false)}},
                },
            },
        },
        {
            OfMCPToolset: &anthropic.BetaManagedAgentsMCPToolsetParams{
                MCPServerName: "github",
            },
        },
    },
})
if err != nil {
    panic(err)
}

// Session attaches vault(s) containing credentials for those MCP server URLs
session, err := client.Beta.Sessions.New(ctx, anthropic.BetaSessionNewParams{
    Agent: anthropic.BetaSessionNewParamsAgentUnion{
        OfBetaManagedAgentsAgent: &anthropic.BetaManagedAgentsAgentParams{
            ID:      agent.ID,
            Version: anthropic.Int(agent.Version),
        },
    },
    EnvironmentID: environment.ID,
    VaultIDs:      []string{vault.ID},
    AsyncTools: anthropic.BetaManagedAgentsSessionAsyncToolsParamsUnion{
        OfEnabled: &anthropic.BetaManagedAgentsSessionAsyncToolsEnabledParams{},
    },
})
if err != nil {
    panic(err)
}
```

See `shared/managed-agents-tools.md` §Vaults for creating vaults and adding credentials.

---

## Vaults

```go
// Create a vault
vault, err := client.Beta.Vaults.New(ctx, anthropic.BetaVaultNewParams{
    DisplayName: "Alice",
    Metadata:    map[string]string{"external_user_id": "usr_abc123"},
})
if err != nil {
    panic(err)
}

// Add an OAuth credential
credential, err := client.Beta.Vaults.Credentials.New(ctx, vault.ID, anthropic.BetaVaultCredentialNewParams{
    DisplayName: anthropic.String("Alice's Slack"),
    Auth: anthropic.BetaVaultCredentialNewParamsAuthUnion{
        OfMCPOAuth: &anthropic.BetaManagedAgentsMCPOAuthCreateParams{
            MCPServerURL: "https://mcp.slack.com/mcp",
            AccessToken:  "xoxp-...",
            ExpiresAt:    anthropic.Time(time.Date(2026, time.April, 15, 0, 0, 0, 0, time.UTC)),
            Refresh: anthropic.BetaManagedAgentsMCPOAuthRefreshParams{
                TokenEndpoint: "https://slack.com/api/oauth.v2.access",
                ClientID:      "1234567890.0987654321",
                Scope:         anthropic.String("channels:read chat:write"),
                RefreshToken:  "xoxe-1-...",
                TokenEndpointAuth: anthropic.BetaManagedAgentsMCPOAuthRefreshParamsTokenEndpointAuthUnion{
                    OfClientSecretPost: &anthropic.BetaManagedAgentsTokenEndpointAuthPostParam{
                        ClientSecret: "abc123...",
                    },
                },
            },
        },
    },
})
if err != nil {
    panic(err)
}

// Rotate the credential (e.g., after a token refresh)
_, err = client.Beta.Vaults.Credentials.Update(ctx, credential.ID, anthropic.BetaVaultCredentialUpdateParams{
    VaultID: vault.ID,
    Auth: anthropic.BetaVaultCredentialUpdateParamsAuthUnion{
        OfMCPOAuth: &anthropic.BetaManagedAgentsMCPOAuthUpdateParams{
            AccessToken: anthropic.String("xoxp-new-..."),
            ExpiresAt:   anthropic.Time(time.Date(2026, time.May, 15, 0, 0, 0, 0, time.UTC)),
            Refresh: anthropic.BetaManagedAgentsMCPOAuthRefreshUpdateParams{
                RefreshToken: anthropic.String("xoxe-1-new-..."),
            },
        },
    },
})
if err != nil {
    panic(err)
}

// Archive a vault
_, err = client.Beta.Vaults.Archive(ctx, vault.ID, anthropic.BetaVaultArchiveParams{})
if err != nil {
    panic(err)
}
```

---

## GitHub Repository Integration

Mount a GitHub repository as a session resource (a vault holds the GitHub MCP credential):

```go
session, err := client.Beta.Sessions.New(ctx, anthropic.BetaSessionNewParams{
    Agent:         anthropic.BetaSessionNewParamsAgentUnion{OfString: anthropic.String(agent.ID)},
    EnvironmentID: environment.ID,
    VaultIDs:      []string{vault.ID},
    AsyncTools: anthropic.BetaManagedAgentsSessionAsyncToolsParamsUnion{
        OfEnabled: &anthropic.BetaManagedAgentsSessionAsyncToolsEnabledParams{},
    },
    Resources: []anthropic.BetaSessionNewParamsResourceUnion{
        {
            OfGitHubRepository: &anthropic.BetaManagedAgentsGitHubRepositoryResourceParams{
                URL:                "https://github.com/org/repo",
                MountPath:          anthropic.String("/workspace/repo"),
                AuthorizationToken: "ghp_your_github_token",
            },
        },
    },
})
if err != nil {
    panic(err)
}
```

Multiple repositories on the same session:

```go
resources := []anthropic.BetaSessionNewParamsResourceUnion{
    {
        OfGitHubRepository: &anthropic.BetaManagedAgentsGitHubRepositoryResourceParams{
            URL:                "https://github.com/org/frontend",
            MountPath:          anthropic.String("/workspace/frontend"),
            AuthorizationToken: "ghp_your_github_token",
        },
    },
    {
        OfGitHubRepository: &anthropic.BetaManagedAgentsGitHubRepositoryResourceParams{
            URL:                "https://github.com/org/backend",
            MountPath:          anthropic.String("/workspace/backend"),
            AuthorizationToken: "ghp_your_github_token",
        },
    },
}
```

Rotating a repository's authorization token:

```go
listed, err := client.Beta.Sessions.Resources.List(ctx, session.ID, anthropic.BetaSessionResourceListParams{})
if err != nil {
    panic(err)
}
repoResourceID := listed.Data[0].ID

_, err = client.Beta.Sessions.Resources.Update(ctx, repoResourceID, anthropic.BetaSessionResourceUpdateParams{
    SessionID:          session.ID,
    AuthorizationToken: "ghp_your_new_github_token",
})
if err != nil {
    panic(err)
}
```
