# OpenTelemetry Tracing - Java

Code for the steps in `shared/opentelemetry.md`. Read that file first: it covers what to check before adding tracing, the install table, the option table, content modes, API tracing and its destinations, and the span reference.

## Register a tracer provider

This example prints each span to the console. Register the tracer provider before the first call that should be traced.

```java
var tracerProvider = SdkTracerProvider.builder()
    .addSpanProcessor(SimpleSpanProcessor.create(LoggingSpanExporter.create()))
    .build();
OpenTelemetrySdk.builder()
    .setTracerProvider(tracerProvider)
    // Built in code, OpenTelemetry for Java registers no propagator either.
    .setPropagators(ContextPropagators.create(W3CTraceContextPropagator.getInstance()))
    .buildAndRegisterGlobal();

var client = AnthropicOkHttpClient.fromEnv();
// ... make calls ...
tracerProvider.close();
```

## Configure the SDK

```java
import com.anthropic.core.RequestOptions;
import com.anthropic.core.opentelemetry.OpenTelemetryContentMode;
import com.anthropic.core.opentelemetry.OpenTelemetryOptions;
import com.anthropic.core.opentelemetry.OpenTelemetryRequestOptions;

// A client reads the environment variables only when built with fromEnv(). The system
// properties anthropic.openTelemetry, anthropic.openTelemetryTracesContentMode and
// anthropic.openTelemetryTracesMaxContentBytes take precedence over the environment.
// Start from OpenTelemetryOptions.fromEnv() to keep the options fromEnv() read.
var envOptions = OpenTelemetryOptions.fromEnv();
var client = AnthropicOkHttpClient.builder()
    .fromEnv()
    .openTelemetry(envOptions.toBuilder()
        .tracerProvider(tracerProvider)
        .traces(envOptions.traces().toBuilder()
            .contentMode(OpenTelemetryContentMode.CONTENT)
            .build())
        .build())
    .build();
var quietClient = AnthropicOkHttpClient.builder().fromEnv().openTelemetry(false).build();

// Conversation ID in the request options of one call.
var message = client.messages().create(params, RequestOptions.builder()
    .openTelemetry(OpenTelemetryRequestOptions.builder().conversationId("conv_42").build())
    .build());
```

## Connect API spans to your own traces

Call the SDK from inside one of your own spans, so your span contains the SDK span, which contains the API span.

```java
Span span = tracer.spanBuilder("summarize_issues").startSpan();
try (Scope scope = span.makeCurrent()) {
    // ... send the session event ...
} finally {
    span.end();
}
```

Without the SDK (raw HTTP or another client), inject the active span's trace context into the request headers:

`W3CTraceContextPropagator.getInstance().inject(Context.current(), requestBuilder, HttpRequest.Builder::header)`

After the SDK setup, offer setting up Claude API tracing where `shared/opentelemetry.md` -> SDK tracing vs API tracing says to, if you didn't already.
