# Managed Agents - Java

> **Bindings not shown here:** This README covers the most common managed-agents flows for Java. If you need a class, method, namespace, field, or behavior that isn't shown, fetch the Java SDK repo **or the relevant docs page** from `shared/live-sources.md` rather than guess. Do not extrapolate from cURL shapes or another language's SDK.

> **Agents are persistent - create once, reference by ID.** Store the agent ID returned by `client.beta().agents().create` and pass it to every subsequent `client.beta().sessions().create`; do not call `agents().create` in the request path. **Recommended:** define agents and environments as version-controlled files synced with `ant apply` - see `shared/anthropic-cli.md` (its live-docs URL is in `shared/live-sources.md`). The CLI owns the control plane (create/update); your code owns the data plane (sessions with the stored ID). The examples below show in-code creation for when you must provision programmatically; in production the create call belongs in setup, not in the request path.

## Installation

```xml
<dependency>
    <groupId>com.anthropic</groupId>
    <artifactId>anthropic-java</artifactId>
    <version>3.24.0</version>
</dependency>
```

## Client Initialization

```java
import com.anthropic.client.okhttp.AnthropicOkHttpClient;

// Default - resolves credentials from the environment:
// ANTHROPIC_API_KEY, or ANTHROPIC_AUTH_TOKEN, or an `ant auth login` profile.
// Prefer this for local dev; don't hardcode a key.
var client = AnthropicOkHttpClient.fromEnv();
```

---

## Create an Environment

```java
import com.anthropic.models.beta.environments.BetaCloudConfigParams;
import com.anthropic.models.beta.environments.BetaLimitedNetworkParams;
import com.anthropic.models.beta.environments.EnvironmentCreateParams;

var environment = client.beta().environments().create(EnvironmentCreateParams.builder()
    .name("my-dev-env")
    .config(BetaCloudConfigParams.builder()
        .networking(BetaLimitedNetworkParams.builder()
            .allowPackageManagers(true)
            .allowMcpServers(true)
            .build())
        .build())
    .build());
System.out.println("Environment ID: " + environment.id()); // env_...
```

---

## Create an Agent (required first step)

> Warning: **A session needs an agent that already exists.** Model, system, and tools are set on the agent object; a session can override them for that session only, with the `agent_with_overrides` form of `agent` (`shared/managed-agents-core.md` § Override agent configuration for a session). Always start with `client.beta().agents().create()` - the session takes `.agent(agent.id())` or the typed `BetaManagedAgentsAgentParams.builder()...build()`.

### Minimal

The examples on this page turn both web tools off. Set `enabled` to true on `web_fetch` / `web_search` only when the job as described needs the web (a general-purpose or open-ended job stays off; tell the user how to switch it on) - see `shared/managed-agents-tools.md` § Agent Toolset. They also set the `auto` permission policy (Java SDK 2.63.0+), under which a call can pause for your approval - the event loop under Stream Events answers it. When nobody is watching the run, answer `deny`; never answer `allow` to every paused call.

```java
import com.anthropic.models.beta.agents.AgentCreateParams;
import com.anthropic.models.beta.agents.BetaManagedAgentsAgentToolset20260401Params;
import com.anthropic.models.beta.agents.BetaManagedAgentsAgentToolsetDefaultConfigParams;
import com.anthropic.models.beta.agents.BetaManagedAgentsAutoPolicy;
import com.anthropic.models.beta.agents.BetaManagedAgentsModel;
import com.anthropic.models.beta.agents.BetaManagedAgentsWebFetchToolConfigParams;
import com.anthropic.models.beta.agents.BetaManagedAgentsWebSearchToolConfigParams;
import com.anthropic.models.beta.sessions.BetaManagedAgentsAgentParams;
import com.anthropic.models.beta.sessions.BetaManagedAgentsSessionAsyncToolsEnabledParams;
import com.anthropic.models.beta.sessions.SessionCreateParams;

// 1. Create the agent (reusable, versioned)
var agent = client.beta().agents().create(AgentCreateParams.builder()
    .name("Coding Assistant")
    .model(BetaManagedAgentsModel.of("claude-opus-5-6"))
    .system("You are a helpful coding assistant.")
    .addTool(BetaManagedAgentsAgentToolset20260401Params.builder()
        .defaultConfig(BetaManagedAgentsAgentToolsetDefaultConfigParams.builder()
            .permissionPolicy(BetaManagedAgentsAutoPolicy.builder().build())
            .build())
        .addConfig(BetaManagedAgentsWebFetchToolConfigParams.builder().enabled(false).build())
        .addConfig(BetaManagedAgentsWebSearchToolConfigParams.builder().enabled(false).build())
        .build())
    .build());

// 2. Start a session
var session = client.beta().sessions().create(SessionCreateParams.builder()
    .agent(BetaManagedAgentsAgentParams.builder()
        .id(agent.id())
        .version(agent.version())
        .build())
    .environmentId(environment.id())
    .asyncTools(BetaManagedAgentsSessionAsyncToolsEnabledParams.builder().build())
    .title("Quickstart session")
    .build());
System.out.println("Session ID: " + session.id());
System.out.println("Trace: https://platform.claude.com/workspaces/default/agents/sessions/" + session.id()); // swap 'default' for your workspace ID if the API key is not in the Default workspace
```

### Updating an Agent

An update that changes the agent creates a new version; the agent object is immutable per version.

```java
import com.anthropic.models.beta.agents.AgentUpdateParams;

var updatedAgent = client.beta().agents().update(agent.id(), AgentUpdateParams.builder()
    .version(agent.version())
    .system("You are a helpful coding agent. Always write tests.")
    .build());
System.out.println("New version: " + updatedAgent.version());

// List all versions
for (var version : client.beta().agents().versions().list(agent.id()).autoPager()) {
    System.out.println("Version " + version.version() + ": " + version.updatedAt());
}

// Archive the agent
var archived = client.beta().agents().archive(agent.id());
System.out.println("Archived at: " + archived.archivedAt().orElseThrow());
```

---

## Send a User Message

```java
import com.anthropic.models.beta.sessions.events.BetaManagedAgentsUserMessageEventParams;
import com.anthropic.models.beta.sessions.events.EventSendParams;

client.beta().sessions().events().send(session.id(), EventSendParams.builder()
    .addEvent(BetaManagedAgentsUserMessageEventParams.builder()
        .addTextContent("Review the auth module")
        .build())
    .build());
```

> Tip: **Stream-first:** Open the stream *before* sending the message. The stream only delivers events that occur after it opens. See [Steering Patterns](../../shared/managed-agents-events.md#steering-patterns).

---

## Stream Events (SSE)

```java
import com.anthropic.models.beta.sessions.events.BetaManagedAgentsAgentEvaluatedPermission;
import com.anthropic.models.beta.sessions.events.BetaManagedAgentsUserToolConfirmationEventParams;
import java.util.Optional;
import java.util.function.BiConsumer;

// Answers a tool call that paused for your decision (always_ask, or auto with no determination)
BiConsumer<String, Boolean> confirm = (toolUseId, allow) ->
    client.beta().sessions().events().send(session.id(), EventSendParams.builder()
        .addEvent(BetaManagedAgentsUserToolConfirmationEventParams.builder()
            .toolUseId(toolUseId)
            .result(allow
                ? BetaManagedAgentsUserToolConfirmationEventParams.Result.ALLOW
                : BetaManagedAgentsUserToolConfirmationEventParams.Result.DENY)
            .build())
        .build());
var ask = Optional.of(BetaManagedAgentsAgentEvaluatedPermission.ASK);

// Open the stream first, then send the user message
try (var stream = client.beta().sessions().events().streamStreaming(session.id())) {
    client.beta().sessions().events().send(session.id(), EventSendParams.builder()
        .addEvent(BetaManagedAgentsUserMessageEventParams.builder()
            .addTextContent("Summarize the repo README")
            .build())
        .build());

    // Iterating the stream directly needs Java SDK 3.3.0+
    for (var event : stream) {
        if (event.isAgentMessage()) {
            event.asAgentMessage().content().forEach(block -> block.text().ifPresent(textBlock -> System.out.print(textBlock.text())));
        } else if (event.isAgentToolUse()) {
            var call = event.asAgentToolUse();
            System.out.println("\n[Using tool: " + call.name() + "]");
            // you write approve(): ask a person or apply your own rule; deny when unattended
            if (call.evaluatedPermission().equals(ask)) confirm.accept(call.id(), approve(event));
        } else if (event.isAgentMcpToolUse()) {
            var call = event.asAgentMcpToolUse();
            if (call.evaluatedPermission().equals(ask)) confirm.accept(call.id(), approve(event));
        } else if (event.isSessionStatusIdle()) {
            // requires_action: waiting on you, keep streaming
            if (!event.asSessionStatusIdle().stopReason().isRequiresAction()) break;
        } else if (event.isSessionError()) {
            System.out.println("\n[Error]"); // work can stay open, so keep streaming
        } else if (event.isSessionStatusTerminated()) {
            break;
        }
    }
}
```

### Reconnecting and Tailing

When reconnecting mid-session, list past events first to dedupe, then tail live events. Answer paused calls as in the loop above, including an `ask` in the history that has no confirmation and no result. The cross-variant `id` field is read from the raw `_json()` value:

```java
import com.anthropic.core.JsonValue;
import java.util.HashSet;
import java.util.Map;
import java.util.Optional;

try (var stream = client.beta().sessions().events().streamStreaming(session.id())) {
    // Stream is open and buffering. List history before tailing live.
    var seenEventIds = new HashSet<String>();
    for (var past : client.beta().sessions().events().list(session.id()).autoPager()) {
        Optional<Map<String, JsonValue>> obj = past._json().orElseThrow().asObject();
        seenEventIds.add(obj.orElseThrow().get("id").asStringOrThrow());
    }

    // Tail live events, skipping anything already seen
    for (var event : stream) {
        Optional<Map<String, JsonValue>> obj = event._json().orElseThrow().asObject();
        if (!seenEventIds.add(obj.orElseThrow().get("id").asStringOrThrow())) continue;
        if (event.isAgentMessage()) {
            event.asAgentMessage().content().forEach(block -> block.text().ifPresent(textBlock -> System.out.print(textBlock.text())));
        } else if (event.isSessionStatusIdle()) {
            // requires_action: keep streaming; answer each call at its own event, as under Stream Events
            if (!event.asSessionStatusIdle().stopReason().isRequiresAction()) break;
        }
    }
}
```

---

## Provide Custom Tool Result

Check the event's `evaluated_permission` first: confirm an `ask` before running the tool, and never run or answer a `deny` (`shared/managed-agents-tools.md` -> Custom Tools).

```java
import com.anthropic.models.beta.sessions.events.BetaManagedAgentsUserCustomToolResultEventParams;
import com.anthropic.models.beta.sessions.events.EventSendParams;

client.beta().sessions().events().send(session.id(), EventSendParams.builder()
    .addEvent(BetaManagedAgentsUserCustomToolResultEventParams.builder()
        .customToolUseId("sevt_abc123") // the agent.custom_tool_use event's id
        .addTextContent("All 42 tests passed.")
        .build())
    .build());
```

---

## Poll Events

```java
for (var event : client.beta().sessions().events().list(session.id()).autoPager()) {
    System.out.println(event.type() + ": " + event);
}
```

---

## Upload a File

```java
import com.anthropic.models.beta.files.FileUploadParams;
import com.anthropic.models.beta.sessions.BetaManagedAgentsFileResourceParams;
import java.nio.file.Path;

var dataCsv = Path.of("data.csv");

var file = client.beta().files().upload(FileUploadParams.builder()
    .file(dataCsv)
    .build());
System.out.println("File ID: " + file.id());

// Mount in a session
var session = client.beta().sessions().create(SessionCreateParams.builder()
    .agent(agent.id())
    .environmentId(environment.id())
    .asyncTools(BetaManagedAgentsSessionAsyncToolsEnabledParams.builder().build())
    .addResource(BetaManagedAgentsFileResourceParams.builder()
        .fileId(file.id())
        .mountPath("/data.csv")
        .build())
    .build());
```

### Add and Manage Resources on an Existing Session

```java
import com.anthropic.models.beta.sessions.resources.ResourceAddParams;
import com.anthropic.models.beta.sessions.resources.ResourceDeleteParams;

// Attach an additional file to an open session
var resource = client.beta().sessions().resources().add(session.id(), ResourceAddParams.builder()
    .betaManagedAgentsFileResourceParams(BetaManagedAgentsFileResourceParams.builder()
        .fileId(file.id())
        .build())
    .build());
System.out.println(resource.id()); // "sesrsc_01ABC..."

// List resources on the session - entries are a discriminated union
var listed = client.beta().sessions().resources().list(session.id());
for (var entry : listed.data()) {
    if (entry.isFile()) {
        var fileResource = entry.asFile();
        System.out.println(fileResource.id() + " " + fileResource._type());
    } else if (entry.isGitHubRepository()) {
        var repoResource = entry.asGitHubRepository();
        System.out.println(repoResource.id() + " " + repoResource._type());
    }
}

// Detach a resource
client.beta().sessions().resources().delete(resource.id(), ResourceDeleteParams.builder()
    .sessionId(session.id())
    .build());
```

---

## List and Download Session Files

```java
import com.anthropic.models.beta.files.FileListParams;
import java.nio.file.Files;
import java.nio.file.Path;
import java.nio.file.StandardCopyOption;

var outDir = Files.createDirectories(Path.of("session_files", session.id()));
var page = client.beta().files().list(FileListParams.builder()
    .scopeId(session.id())
    .addBeta("managed-agents-2026-04-01")
    .build());
for (var entry : page.autoPager()) {
    if (!entry.downloadable().orElse(false)) continue; // the list also holds the files you mounted
    // The agent or the uploader chose entry.filename(), so save by file ID.
    try (var download = client.files().download(entry.id())) {
        Files.copy(download.body(), outDir.resolve(entry.id()), StandardCopyOption.REPLACE_EXISTING);
    }
    System.out.println(entry.id() + " " + entry.filename());
}
```

Output files can take a few seconds to be listed after the session goes idle (`shared/managed-agents-environments.md` -> Session outputs).

---

## Session Management

```java
// List environments
var environments = client.beta().environments().list();

// Retrieve a specific environment
var env = client.beta().environments().retrieve(environment.id());

// Archive an environment (read-only, existing sessions continue)
client.beta().environments().archive(environment.id());

// Delete an environment (only if no sessions reference it)
client.beta().environments().delete(environment.id());

// Delete a session
client.beta().sessions().delete(session.id());
```

---

## Verify a Webhook

`unwrap` checks the signature and timestamp and parses the event, or throws `AnthropicWebhookException`. A client built with `fromEnv()` reads the secret from `ANTHROPIC_WEBHOOK_SIGNING_KEY`. Event types and retries are in `shared/managed-agents-webhooks.md`.

```java
import com.anthropic.core.UnwrapWebhookParams;
import com.anthropic.core.http.Headers;

var webhookEvent = client.beta().webhooks().unwrap(UnwrapWebhookParams.builder()
    .body(rawBody) // the request body as received, not re-serialized
    .headers(Headers.builder().putAll(requestHeaders).build()) // Map<String, List<String>>
    .build());
```

---

## MCP Server Integration

```java
import com.anthropic.models.beta.agents.BetaManagedAgentsMcpToolsetParams;
import com.anthropic.models.beta.agents.BetaManagedAgentsUrlMcpServerParams;

// Agent declares MCP server (no auth here - auth goes in a vault)
var agent = client.beta().agents().create(AgentCreateParams.builder()
    .name("GitHub Assistant")
    .model(BetaManagedAgentsModel.of("claude-opus-5-6"))
    .addMcpServer(BetaManagedAgentsUrlMcpServerParams.builder()
        .name("github")
        .url("https://api.githubcopilot.com/mcp/")
        .build())
    .addTool(BetaManagedAgentsAgentToolset20260401Params.builder()
        .defaultConfig(BetaManagedAgentsAgentToolsetDefaultConfigParams.builder()
            .permissionPolicy(BetaManagedAgentsAutoPolicy.builder().build())
            .build())
        .addConfig(BetaManagedAgentsWebFetchToolConfigParams.builder().enabled(false).build())
        .addConfig(BetaManagedAgentsWebSearchToolConfigParams.builder().enabled(false).build())
        .build())
    .addTool(BetaManagedAgentsMcpToolsetParams.builder()
        .mcpServerName("github")
        .build())
    .build());

// Session attaches vault(s) containing credentials for those MCP server URLs
var session = client.beta().sessions().create(SessionCreateParams.builder()
    .agent(BetaManagedAgentsAgentParams.builder()
        .id(agent.id())
        .version(agent.version())
        .build())
    .environmentId(environment.id())
    .asyncTools(BetaManagedAgentsSessionAsyncToolsEnabledParams.builder().build())
    .addVaultId(vault.id())
    .build());
```

See `shared/managed-agents-tools.md` §Vaults for creating vaults and adding credentials.

---

## Vaults

```java
import com.anthropic.core.JsonValue;
import com.anthropic.models.beta.vaults.VaultCreateParams;
import com.anthropic.models.beta.vaults.credentials.BetaManagedAgentsMcpOAuthCreateParams;
import com.anthropic.models.beta.vaults.credentials.BetaManagedAgentsMcpOAuthRefreshParams;
import com.anthropic.models.beta.vaults.credentials.BetaManagedAgentsMcpOAuthRefreshUpdateParams;
import com.anthropic.models.beta.vaults.credentials.BetaManagedAgentsMcpOAuthUpdateParams;
import com.anthropic.models.beta.vaults.credentials.CredentialCreateParams;
import com.anthropic.models.beta.vaults.credentials.CredentialUpdateParams;
import java.time.OffsetDateTime;

// Create a vault
var vault = client.beta().vaults().create(VaultCreateParams.builder()
    .displayName("Alice")
    .metadata(VaultCreateParams.Metadata.builder()
        .putAdditionalProperty("external_user_id", JsonValue.from("usr_abc123"))
        .build())
    .build());
System.out.println(vault.id()); // "vlt_01ABC..."

// Add an OAuth credential
var credential = client.beta().vaults().credentials().create(vault.id(),
    CredentialCreateParams.builder()
        .displayName("Alice's Slack")
        .auth(BetaManagedAgentsMcpOAuthCreateParams.builder()
            .mcpServerUrl("https://mcp.slack.com/mcp")
            .accessToken("xoxp-...")
            .expiresAt(OffsetDateTime.parse("2026-04-15T00:00:00Z"))
            .refresh(BetaManagedAgentsMcpOAuthRefreshParams.builder()
                .tokenEndpoint("https://slack.com/api/oauth.v2.access")
                .clientId("1234567890.0987654321")
                .scope("channels:read chat:write")
                .refreshToken("xoxe-1-...")
                .clientSecretPostTokenEndpointAuth("abc123...")
                .build())
            .build())
        .build());

// Rotate the credential (e.g., after a token refresh)
client.beta().vaults().credentials().update(credential.id(),
    CredentialUpdateParams.builder()
        .vaultId(vault.id())
        .auth(BetaManagedAgentsMcpOAuthUpdateParams.builder()
            .accessToken("xoxp-new-...")
            .expiresAt(OffsetDateTime.parse("2026-05-15T00:00:00Z"))
            .refresh(BetaManagedAgentsMcpOAuthRefreshUpdateParams.builder()
                .refreshToken("xoxe-1-new-...")
                .build())
            .build())
        .build());

// Archive a vault
client.beta().vaults().archive(vault.id());
```

---

## GitHub Repository Integration

Mount a GitHub repository as a session resource (a vault holds the GitHub MCP credential):

```java
import com.anthropic.models.beta.sessions.BetaManagedAgentsGitHubRepositoryResourceParams;

var session = client.beta().sessions().create(SessionCreateParams.builder()
    .agent(agent.id())
    .environmentId(environment.id())
    .asyncTools(BetaManagedAgentsSessionAsyncToolsEnabledParams.builder().build())
    .addVaultId(vault.id())
    .addResource(BetaManagedAgentsGitHubRepositoryResourceParams.builder()
        .url("https://github.com/org/repo")
        .mountPath("/workspace/repo")
        .authorizationToken("ghp_your_github_token")
        .build())
    .build());
```

Multiple repositories on the same session:

```java
import java.util.List;

var resources = List.of(
    SessionCreateParams.Resource.ofGitHubRepository(BetaManagedAgentsGitHubRepositoryResourceParams.builder()
        .url("https://github.com/org/frontend")
        .mountPath("/workspace/frontend")
        .authorizationToken("ghp_your_github_token")
        .build()),
    SessionCreateParams.Resource.ofGitHubRepository(BetaManagedAgentsGitHubRepositoryResourceParams.builder()
        .url("https://github.com/org/backend")
        .mountPath("/workspace/backend")
        .authorizationToken("ghp_your_github_token")
        .build()));
```

Rotating a repository's authorization token:

```java
import com.anthropic.models.beta.sessions.resources.ResourceUpdateParams;

var listed = client.beta().sessions().resources().list(session.id());
var repoResourceId = listed.data().get(0).asGitHubRepository().id();

client.beta().sessions().resources().update(repoResourceId, ResourceUpdateParams.builder()
    .sessionId(session.id())
    .authorizationToken("ghp_your_new_github_token")
    .build());
```
