# Message Batches - PHP

## Message Batches API

```php
$batch = $client->messages->batches->create(requests: [
    ['customID' => 'req-1', 'params' => ['model' => 'claude-opus-5-6', 'maxTokens' => 1024, 'messages' => [...]]],
    ['customID' => 'req-2', 'params' => [...]],
]);
// Poll $client->messages->batches->retrieve($batch->id) until processingStatus === 'ended'.

foreach ($client->messages->batches->resultsStream($batch->id) as $entry) {
    if ($entry->result->type === 'succeeded') {  // or 'errored', 'canceled', 'expired'
        echo $entry->customID, ': ', $entry->result->message->stopReason, "\n";
    }
}
```

Write the key as `customID` or `custom_id`. `customId` goes out as written, so the request has no `custom_id`. The property on a result is `customID`. Results arrive in any order, so match them on `$entry->customID`. `resultsStream()` is the only results method; `results()` doesn't exist. `->beta->messages->batches` has the same names, and takes `betas:` on both `create()` and `resultsStream()`.

---

