# Client Options - PHP

## Timeouts and retries

`new Client()` has no `timeout:` or `maxRetries:` argument: both are options in `requestOptions:`. The SDK doesn't enforce `'timeout'`, so that option alone has no effect. A real timeout is set on the HTTP client:

```php
use Anthropic\Client;
use GuzzleHttp\Client as GuzzleClient;

$client = new Client(requestOptions: [
    'transporter' => new GuzzleClient(['timeout' => 5.0]),  // seconds
    'maxRetries' => 2,  // the default
]);
```

`requestOptions:` also works per request, on `create()` and the other methods. A timed-out attempt is retried, so wall-clock time can reach the timeout times (`maxRetries` + 1), plus backoff. The call then throws `Anthropic\Core\Exceptions\APIConnectionException`. On `createStream()` the timeout limits only the wait for the response to start. To set it per request there, use `'streamingTransporter' => new GuzzleClient(['timeout' => 5.0, 'stream' => true])`: `'transporter'` is ignored, and without `'stream' => true` nothing arrives until the whole response has, and the timeout limits the whole stream. To limit a stall mid-stream, also set `'read_timeout'` on the Guzzle client; that error comes from the HTTP client, not the SDK.

## Request headers

For a key that isn't scoped to one workspace, pass `workspaceID:` on each `create()` call, or set the header for the whole client with a middleware. The middleware's header also reaches the tool runner and the Managed Agents methods, and a `workspaceID:` on a call still wins over it. Don't use the client's `extraHeaders` for this: the tool runner and the Managed Agents methods send their own `extraHeaders`, which replace the client's.

```php
use Psr\Http\Message\RequestInterface;
use Psr\Http\Message\ResponseInterface;

$workspaceMiddleware = function (RequestInterface $request, callable $next): ResponseInterface {
    if (!$request->hasHeader('anthropic-workspace-id')) {
        $request = $request->withHeader('anthropic-workspace-id', 'wrkspc_...');
    }

    return $next($request);
};

$client = new Client(requestOptions: ['middleware' => [$workspaceMiddleware]]);
```

## Raw responses and headers

`->raw` returns the HTTP response. Its methods take one array of the usual camelCase keys, not named arguments, and `parse()` gives the normal result:

```php
$response = $client->messages->raw->create([
    'model' => 'claude-opus-5-6',
    'maxTokens' => 1024,
    'messages' => [['role' => 'user', 'content' => 'Hello']],
]);

echo $response->getHeaderLine('anthropic-ratelimit-requests-remaining'), "\n";
echo $response->getHeaderLine('anthropic-ratelimit-tokens-reset'), "\n";
$message = $response->parse();
```

`$client->beta->messages->raw` works the same way, with `'betas'` as a key. There is no `withRawResponse()`. On an error, read the headers from the exception's `$e->response`.

## List paging

A list call returns a page, and `foreach` over a page yields pages, not items. Use `pagingEachItem()` to fetch every item, or `getItems()` for the current page only:

```php
foreach ($client->models->list()->pagingEachItem() as $model) {
    echo $model->id, "\n";
}
```

`$client->models->retrieve($id)` fetches one model; its `maxInputTokens` is the context window.
