# Files API - PHP

## Files API

> **Out of beta.** Use `$client->files` with no beta header. This needs SDK 0.43.0 or later. `shared/beta-header-migration.md` says how to move older code off `files-api-2025-04-14`.

```php
use Anthropic\Core\FileParam;

$file = $client->files->upload(
    file: FileParam::fromResource(fopen('upload_me.txt', 'r'), contentType: 'text/plain'),
);

$message = $client->messages->create(
    model: 'claude-opus-5-6',
    maxTokens: 1024,
    messages: [['role' => 'user', 'content' => [
        ['type' => 'document', 'source' => ['type' => 'file', 'fileID' => $file->id]],
        ['type' => 'text', 'text' => 'Summarize this document.'],
    ]]],
);
```

`file:` takes a `FileParam` or a string: a raw `fopen()` handle is a `TypeError`, and a plain string is uploaded as the file's contents, not opened as a path. For content already in memory, use `FileParam::fromString($content, 'name.txt', contentType: 'text/plain')`.

### Set an expiry

`expiresInSeconds` sets when a file expires: a whole number of seconds from 3,600 (1 hour) to 7,776,000 (90 days), counted from the upload. It can't be changed later.

```php
$temporary = $client->files->upload(
    file: FileParam::fromString($content, 'report.txt', contentType: 'text/plain'),
    expiresInSeconds: 86400,
);
echo $temporary->expiresAt?->format(DATE_ATOM), "\n";
```

`expiresAt` is `null` for a file with no expiry. Use `$client->files` with no beta header, as here: requests that send `files-api-2025-04-14` get it back only when set. A message that references an expired file fails. Expiry isn't a guaranteed-deletion control: before relying on it for data handling, read File expiration in `https://platform.claude.com/docs/en/build-with-claude/files.md`.
