# OpenTelemetry Tracing - PHP

Code for the steps in `shared/opentelemetry.md`. Read that file first: it covers what to check before adding tracing, the install table, the option table, content modes, API tracing and its destinations, and the span reference.

## Register a tracer provider

This example prints each span to the console. Register the tracer provider before the first call that should be traced.

```php
use Anthropic\Client;
use OpenTelemetry\API\Trace\Propagation\TraceContextPropagator;
use OpenTelemetry\SDK\Sdk;
use OpenTelemetry\SDK\Trace\SpanExporter\ConsoleSpanExporterFactory;
use OpenTelemetry\SDK\Trace\SpanProcessor\SimpleSpanProcessor;
use OpenTelemetry\SDK\Trace\TracerProvider;

$tracerProvider = new TracerProvider(
    new SimpleSpanProcessor((new ConsoleSpanExporterFactory())->create()),
);
Sdk::builder()
    ->setTracerProvider($tracerProvider)
    // Built in code, OpenTelemetry for PHP registers no propagator either.
    ->setPropagator(TraceContextPropagator::getInstance())
    ->buildAndRegisterGlobal();

$client = new Client();
```

## Configure the SDK

```php
// Use a specific tracer provider and record content.
$client = new Client(
    openTelemetry: ['tracerProvider' => $tracerProvider, 'traces' => ['contentMode' => 'content']],
);

// Turn spans off for one client.
$quietClient = new Client(openTelemetry: false);

// Set a conversation ID in the request options of one call.
$message = $client->messages->create(
    maxTokens: 1024,
    messages: [['role' => 'user', 'content' => 'Hello, Claude']],
    model: 'claude-opus-5-6',
    requestOptions: ['openTelemetry' => ['conversationId' => 'conv_42']],
);
```

## Connect API spans to your own traces

Call the SDK from inside one of your own spans, so your span contains the SDK span, which contains the API span.

```php
use OpenTelemetry\API\Globals;

$tracer = Globals::tracerProvider()->getTracer('my-service');
$span = $tracer->spanBuilder('summarize_issues')->startSpan();
$scope = $span->activate();

try {
    $client->beta->sessions->events->send(
        $session->id,
        events: [
            [
                'type' => 'user.message',
                'content' => [['type' => 'text', 'text' => 'Summarize the open issues']],
            ],
        ],
    );
} finally {
    $scope->detach();
    $span->end();
}
```

Without the SDK (raw HTTP or another client), inject the active span's trace context into the request headers:

`TraceContextPropagator::getInstance()->inject($headers)`

After the SDK setup, offer setting up Claude API tracing where `shared/opentelemetry.md` -> SDK tracing vs API tracing says to, if you didn't already.
