# Managed Agents - PHP

> **Bindings not shown here:** This README covers the most common managed-agents flows for PHP. If you need a class, method, namespace, field, or behavior that isn't shown, fetch the PHP SDK repo **or the relevant docs page** from `shared/live-sources.md` rather than guess. Do not extrapolate from cURL shapes or another language's SDK.

> **Agents are persistent - create once, reference by ID.** Store the agent ID returned by `$client->beta->agents->create` and pass it to every subsequent `->sessions->create`; do not call `agents->create` in the request path. **Recommended:** define agents and environments as version-controlled files synced with `ant apply` - see `shared/anthropic-cli.md` (its live-docs URL is in `shared/live-sources.md`). The CLI owns the control plane (create/update); your code owns the data plane (sessions with the stored ID). The examples below show in-code creation for when you must provision programmatically; in production the create call belongs in setup, not in the request path.

## Installation

```bash
composer require "anthropic-ai/sdk" "guzzlehttp/guzzle"
```

The examples on this page need PHP SDK 1.0.0+; earlier versions require a `type:` argument on most `::with()` calls.

## Client Initialization

```php
use Anthropic\Client;

// Default - resolves credentials from the environment:
// ANTHROPIC_API_KEY, or ANTHROPIC_AUTH_TOKEN, or an `ant auth login` profile.
// Prefer this for local dev; don't hardcode a key.
$client = new Client();

// Explicit API key (only when you must inject a specific key)
$client = new Client(apiKey: 'your-api-key');
```

---

## Create an Environment

```php
$environment = $client->beta->environments->create(
    name: 'my-dev-env',
    config: ['type' => 'cloud', 'networking' => ['type' => 'limited', 'allow_package_managers' => true, 'allow_mcp_servers' => true]],
);
echo "Environment ID: {$environment->id}\n"; // env_...
```

---

## Create an Agent (required first step)

> Warning: **A session needs an agent that already exists.** `model`/`system`/`tools` are set on the agent object; a session can override them for that session only, with the `agent_with_overrides` form of `agent` (`shared/managed-agents-core.md` § Override agent configuration for a session). Always start with `$client->beta->agents->create()` - the session takes `agent: $agent->id` or the typed `BetaManagedAgentsAgentParams::with(id: $agent->id, version: $agent->version)`.

### Minimal

The examples on this page turn both web tools off. Set `enabled` to true on `web_fetch` / `web_search` only when the job as described needs the web (a general-purpose or open-ended job stays off; tell the user how to switch it on) - see `shared/managed-agents-tools.md` § Agent Toolset. They also set the `auto` permission policy, under which a call can pause for your approval - the event loop under Stream Events answers it. When nobody is watching the run, answer `deny`; never answer `allow` to every paused call.

```php
use Anthropic\Beta\Agents\BetaManagedAgentsAgentToolset20260401Params;
use Anthropic\Beta\Agents\BetaManagedAgentsAgentToolsetDefaultConfigParams;
use Anthropic\Beta\Agents\BetaManagedAgentsAutoPolicy;
use Anthropic\Beta\Agents\BetaManagedAgentsWebFetchToolConfigParams;
use Anthropic\Beta\Agents\BetaManagedAgentsWebSearchToolConfigParams;

// 1. Create the agent (reusable, versioned)
$agent = $client->beta->agents->create(
    name: 'Coding Assistant',
    model: 'claude-opus-5-6',
    system: 'You are a helpful coding assistant.',
    tools: [
        BetaManagedAgentsAgentToolset20260401Params::with(
            defaultConfig: BetaManagedAgentsAgentToolsetDefaultConfigParams::with(
                permissionPolicy: BetaManagedAgentsAutoPolicy::with(),
            ),
            configs: [
                BetaManagedAgentsWebFetchToolConfigParams::with(enabled: false),
                BetaManagedAgentsWebSearchToolConfigParams::with(enabled: false),
            ],
        ),
    ],
);

// 2. Start a session
$session = $client->beta->sessions->create(
    agent: ['type' => 'agent', 'id' => $agent->id, 'version' => $agent->version],
    environmentID: $environment->id,
    asyncTools: ['type' => 'enabled'],
    title: 'Quickstart session',
);
echo "Session ID: {$session->id}\n";
echo "Trace: https://platform.claude.com/workspaces/default/agents/sessions/{$session->id}\n"; // swap 'default' for your workspace ID if the API key is not in the Default workspace
```

### Updating an Agent

An update that changes the agent creates a new version; the agent object is immutable per version.

```php
$updatedAgent = $client->beta->agents->update(
    $agent->id,
    version: $agent->version,
    system: 'You are a helpful coding agent. Always write tests.',
);
echo "New version: {$updatedAgent->version}\n";

// List all versions
foreach ($client->beta->agents->versions->list($agent->id)->pagingEachItem() as $version) {
    echo "Version {$version->version}: {$version->updatedAt->format(DateTimeInterface::ATOM)}\n";
}

// Archive the agent
$archived = $client->beta->agents->archive($agent->id);
echo "Archived at: {$archived->archivedAt->format(DateTimeInterface::ATOM)}\n";
```

---

## Send a User Message

```php
$client->beta->sessions->events->send(
    $session->id,
    events: [
        [
            'type' => 'user.message',
            'content' => [['type' => 'text', 'text' => 'Review the auth module']],
        ],
    ],
);
```

> Tip: **Stream-first:** Open the stream *before* sending the message. The stream only delivers events that occur after it opens. See [Steering Patterns](../../shared/managed-agents-events.md#steering-patterns).

---

## Stream Events (SSE)

> Note: **Streaming transporter:** PHP's default buffered PSR-18 client never returns for the open-ended session event stream. Use a streaming Guzzle transporter for `streamStream()` calls - other calls keep the default client.

```php
use Anthropic\Beta\Sessions\Events\ManagedAgentsUserToolConfirmationEventParams;

$streamingClient = new GuzzleHttp\Client(['stream' => true]);

// Open the stream first, then send the user message
$stream = $client->beta->sessions->events->streamStream(
    $session->id,
    requestOptions: ['transporter' => $streamingClient],
);
$client->beta->sessions->events->send(
    $session->id,
    events: [
        [
            'type' => 'user.message',
            'content' => [['type' => 'text', 'text' => 'Summarize the repo README']],
        ],
    ],
);

foreach ($stream as $event) {
    match ($event->type) {
        'agent.message' => array_walk(
            $event->content,
            static fn($block) => $block->type === 'text' ? print($block->text) : null,
        ),
        'agent.tool_use' => print("\n[Using tool: {$event->name}]\n"),
        'session.error' => printf("\n[Error: %s]", $event->error?->message ?? 'unknown'),
        default => null,
    };
    if (in_array($event->type, ['agent.tool_use', 'agent.mcp_tool_use'], true) && $event->evaluatedPermission === 'ask') {
        // Paused for your decision (always_ask, or auto with no determination)
        $client->beta->sessions->events->send(
            $session->id,
            events: [
                ManagedAgentsUserToolConfirmationEventParams::with(
                    // you write approve(): ask a person or apply your own rule; deny when unattended
                    result: approve($event) ? 'allow' : 'deny',
                    toolUseID: $event->id,
                ),
            ],
        );
    }
    // requires_action: waiting on you, keep streaming
    if ($event->type === 'session.status_idle' && $event->stopReason->type !== 'requires_action') {
        break;
    }
    if ($event->type === 'session.status_terminated') {
        break;
    }
}
$stream->close();
```

### Reconnecting and Tailing

When reconnecting mid-session, list past events first to dedupe, then tail live events. Answer paused calls as in the loop above, including an `ask` in the history that has no confirmation and no result.

```php
$stream = $client->beta->sessions->events->streamStream(
    $session->id,
    requestOptions: ['transporter' => $streamingClient],
);

// Stream is open and buffering. List history before tailing live.
$seenEventIds = [];
foreach ($client->beta->sessions->events->list($session->id)->pagingEachItem() as $event) {
    $seenEventIds[$event->id] = true;
}

// Tail live events, skipping anything already seen
foreach ($stream as $event) {
    if (isset($seenEventIds[$event->id])) {
        continue;
    }
    $seenEventIds[$event->id] = true;
    match ($event->type) {
        'agent.message' => array_walk(
            $event->content,
            static fn($block) => $block->type === 'text' ? print($block->text) : null,
        ),
        default => null,
    };
    // requires_action: keep streaming; answer each call at its own event, as under Stream Events
    if ($event->type === 'session.status_idle' && $event->stopReason->type !== 'requires_action') {
        break;
    }
}
$stream->close();
```

---

## Provide Custom Tool Result

Check the event's `evaluated_permission` first: confirm an `ask` before running the tool, and never run or answer a `deny` (`shared/managed-agents-tools.md` -> Custom Tools).

```php
// $event is the agent.custom_tool_use event
$client->beta->sessions->events->send(
    $session->id,
    events: [
        [
            'type' => 'user.custom_tool_result',
            'customToolUseID' => $event->id,
            'content' => [['type' => 'text', 'text' => 'All 42 tests passed.']],
        ],
    ],
);
```

---

## Poll Events

```php
foreach ($client->beta->sessions->events->list($session->id)->pagingEachItem() as $event) {
    echo "{$event->type}: {$event->id}\n";
}
```

---

## Upload a File

```php
use Anthropic\Beta\Sessions\BetaManagedAgentsFileResourceParams;
use Anthropic\Core\FileParam;

$csvPath = 'data.csv';
$file = $client->files->upload(
    file: FileParam::fromResource(fopen($csvPath, 'r'), contentType: 'text/csv'),
);
echo "File ID: {$file->id}\n";

// Mount in a session
$session = $client->beta->sessions->create(
    agent: $agent->id,
    environmentID: $environment->id,
    asyncTools: ['type' => 'enabled'],
    resources: [
        BetaManagedAgentsFileResourceParams::with(
            fileID: $file->id,
            mountPath: '/data.csv',
        ),
    ],
);
```

### Add and Manage Resources on an Existing Session

```php
// Attach an additional file to an open session
$resource = $client->beta->sessions->resources->add(
    $session->id,
    type: 'file',
    fileID: $file->id,
);
echo "{$resource->id}\n"; // "sesrsc_01ABC..."

// List resources on the session
$listed = $client->beta->sessions->resources->list($session->id);
foreach ($listed->data as $entry) {
    if ($entry->type === 'memory_store') continue; // has no id
    echo "{$entry->id} {$entry->type}\n";
}

// Detach a resource
$client->beta->sessions->resources->delete($resource->id, sessionID: $session->id);
```

---

## List and Download Session Files

```php
$files = $client->beta->files->list(
    scopeID: 'sesn_abc123',
    betas: ['managed-agents-2026-04-01'],
);
$content = $client->beta->files->download($files->data[0]->id);
file_put_contents('output.txt', $content);
```

---

## Session Management

```php
// List environments
$environments = $client->beta->environments->list();

// Retrieve a specific environment
$env = $client->beta->environments->retrieve($environment->id);

// Archive an environment (read-only, existing sessions continue)
$client->beta->environments->archive($environment->id);

// Delete an environment (only if no sessions reference it)
$client->beta->environments->delete($environment->id);

// Delete a session
$client->beta->sessions->delete($session->id);
```

---

## Verify a Webhook

`$client->beta->webhooks->unwrap(file_get_contents('php://input'), getallheaders())` checks the signature against `ANTHROPIC_WEBHOOK_SIGNING_KEY` and returns the typed event, or throws `Anthropic\Core\Exceptions\WebhookException`. See `shared/managed-agents-webhooks.md`.

---

## MCP Server Integration

```php
use Anthropic\Beta\Agents\BetaManagedAgentsAgentToolset20260401Params;
use Anthropic\Beta\Agents\BetaManagedAgentsAgentToolsetDefaultConfigParams;
use Anthropic\Beta\Agents\BetaManagedAgentsAutoPolicy;
use Anthropic\Beta\Agents\BetaManagedAgentsMCPToolsetParams;
use Anthropic\Beta\Agents\BetaManagedAgentsURLMCPServerParams;
use Anthropic\Beta\Agents\BetaManagedAgentsWebFetchToolConfigParams;
use Anthropic\Beta\Agents\BetaManagedAgentsWebSearchToolConfigParams;
use Anthropic\Beta\Sessions\BetaManagedAgentsAgentParams;

// Agent declares MCP server (no auth here - auth goes in a vault)
$agent = $client->beta->agents->create(
    name: 'GitHub Assistant',
    model: 'claude-opus-5-6',
    mcpServers: [
        BetaManagedAgentsURLMCPServerParams::with(
            name: 'github',
            url: 'https://api.githubcopilot.com/mcp/',
        ),
    ],
    tools: [
        BetaManagedAgentsAgentToolset20260401Params::with(
            defaultConfig: BetaManagedAgentsAgentToolsetDefaultConfigParams::with(
                permissionPolicy: BetaManagedAgentsAutoPolicy::with(),
            ),
            configs: [
                BetaManagedAgentsWebFetchToolConfigParams::with(enabled: false),
                BetaManagedAgentsWebSearchToolConfigParams::with(enabled: false),
            ],
        ),
        BetaManagedAgentsMCPToolsetParams::with(
            mcpServerName: 'github',
        ),
    ],
);

// Session attaches vault(s) containing credentials for those MCP server URLs
$session = $client->beta->sessions->create(
    agent: BetaManagedAgentsAgentParams::with(
        id: $agent->id,
        version: $agent->version,
    ),
    environmentID: $environment->id,
    asyncTools: ['type' => 'enabled'],
    vaultIDs: [$vault->id],
);
```

See `shared/managed-agents-tools.md` §Vaults for creating vaults and adding credentials.

---

## Vaults

```php
// Create a vault
$vault = $client->beta->vaults->create(
    displayName: 'Alice',
    metadata: ['external_user_id' => 'usr_abc123'],
);
echo $vault->id . "\n"; // "vlt_01ABC..."

// Add an OAuth credential
$credential = $client->beta->vaults->credentials->create(
    vaultID: $vault->id,
    displayName: "Alice's Slack",
    auth: [
        'type' => 'mcp_oauth',
        'mcp_server_url' => 'https://mcp.slack.com/mcp',
        'access_token' => 'xoxp-...',
        'expires_at' => '2026-04-15T00:00:00Z',
        'refresh' => [
            'token_endpoint' => 'https://slack.com/api/oauth.v2.access',
            'client_id' => '1234567890.0987654321',
            'scope' => 'channels:read chat:write',
            'refresh_token' => 'xoxe-1-...',
            'token_endpoint_auth' => [
                'type' => 'client_secret_post',
                'client_secret' => 'abc123...',
            ],
        ],
    ],
);

// Rotate the credential (e.g., after a token refresh)
$client->beta->vaults->credentials->update(
    $credential->id,
    vaultID: $vault->id,
    auth: [
        'type' => 'mcp_oauth',
        'access_token' => 'xoxp-new-...',
        'expires_at' => '2026-05-15T00:00:00Z',
        'refresh' => ['refresh_token' => 'xoxe-1-new-...'],
    ],
);

// Archive a vault
$client->beta->vaults->archive($vault->id);
```

---

## GitHub Repository Integration

Mount a GitHub repository as a session resource (a vault holds the GitHub MCP credential):

```php
$session = $client->beta->sessions->create(
    agent: $agent->id,
    environmentID: $environment->id,
    asyncTools: ['type' => 'enabled'],
    vaultIDs: [$vault->id],
    resources: [
        [
            'type' => 'github_repository',
            'url' => 'https://github.com/org/repo',
            'mount_path' => '/workspace/repo',
            'authorization_token' => 'ghp_your_github_token',
        ],
    ],
);
```

Multiple repositories on the same session:

```php
$resources = [
    [
        'type' => 'github_repository',
        'url' => 'https://github.com/org/frontend',
        'mount_path' => '/workspace/frontend',
        'authorization_token' => 'ghp_your_github_token',
    ],
    [
        'type' => 'github_repository',
        'url' => 'https://github.com/org/backend',
        'mount_path' => '/workspace/backend',
        'authorization_token' => 'ghp_your_github_token',
    ],
];
```

Rotating a repository's authorization token:

```php
$listed = $client->beta->sessions->resources->list($session->id);
$repoResourceId = $listed->data[0]->id;

$client->beta->sessions->resources->update(
    $repoResourceId,
    sessionID: $session->id,
    authorizationToken: 'ghp_your_new_github_token',
);
```
