# Claude API - Python

## Installation

```bash
pip install anthropic
```

## Client Initialization

```python
import anthropic

# Default - resolves credentials from the environment:
# ANTHROPIC_API_KEY, or ANTHROPIC_AUTH_TOKEN, or an `ant auth login` profile.
# Prefer this for local dev; don't hardcode a key.
client = anthropic.Anthropic()

# Explicit API key (only when you must inject a specific key)
client = anthropic.Anthropic(api_key="your-api-key")

client = anthropic.Anthropic(default_headers={"anthropic-workspace-id": "wrkspc_..."})  # key not scoped to one workspace

# Async client
async_client = anthropic.AsyncAnthropic()
```

---

## Client Configuration

### Per-request overrides

Use `with_options()` to override client settings for a single call without mutating the client:

```python
client.with_options(timeout=5.0, max_retries=5).messages.create(
    model="claude-opus-5-6",
    max_tokens=1024,
    messages=[{"role": "user", "content": "Hello"}],
)
```

### Timeouts

Default request timeout is 10 minutes. Pass a float (seconds) or an `anthropic.Timeout` for granular control. On timeout the SDK raises `anthropic.APITimeoutError` (and retries per `max_retries`).

```python
client = anthropic.Anthropic(timeout=20.0)
client = anthropic.Anthropic(
    timeout=anthropic.Timeout(60.0, read=5.0, write=10.0, connect=2.0),
)
```

Since 1.0, `anthropic` is built on [`httpx2`](https://pypi.org/project/httpx2/), not `httpx`. `anthropic.Timeout` is `httpx2.Timeout`; if you import the HTTP library yourself, write `import httpx2 as httpx` - an object from the `httpx` package (`httpx.Timeout`, `httpx.Client`, transports, limits) is rejected or fails at request time. Existing `httpx`-era code is covered by the [v1 migration guide](https://github.com/anthropics/anthropic-sdk-python/blob/main/MIGRATION.md) and `/claude-api upgrade python`.

### Retries

The SDK auto-retries connection errors, 408, 409, 429, and >=500 with exponential backoff (default 2 retries). Set `max_retries` on the client or via `with_options()`; `max_retries=0` disables.

### Async performance (aiohttp backend)

For high-concurrency async workloads, install `anthropic[aiohttp]` and pass `DefaultAioHttpClient` instead of the default httpx2 backend:

```python
from anthropic import AsyncAnthropic, DefaultAioHttpClient

async with AsyncAnthropic(http_client=DefaultAioHttpClient()) as client:
    ...
```

### Custom HTTP client (proxy, base URL)

Use `DefaultHttpxClient` / `DefaultAsyncHttpxClient` - not a raw `httpx2.Client` (and never a client from the `httpx` package) - so the SDK's default timeouts and connection limits are preserved:

```python
from anthropic import Anthropic, DefaultHttpxClient

client = Anthropic(
    base_url="http://my.test.server.example.com:8083",  # or ANTHROPIC_BASE_URL env var
    http_client=DefaultHttpxClient(proxy="http://my.test.proxy.example.com"),
)
```

### Logging

Set `ANTHROPIC_LOG=debug` (or `info`) to enable SDK logging via the standard `logging` module.

---

## Basic Message Request

```python
response = client.messages.create(
    model="claude-opus-5-6",
    max_tokens=16000,
    messages=[
        {"role": "user", "content": "What is the capital of France?"}
    ]
)
# response.content is a list of content block objects (TextBlock, ThinkingBlock,
# ToolUseBlock, ...). Check .type before accessing .text.
for block in response.content:
    if block.type == "text":
        print(block.text)
```

---

## System Prompts

```python
response = client.messages.create(
    model="claude-opus-5-6",
    max_tokens=16000,
    system="You are a helpful coding assistant. Always provide examples in Python.",
    messages=[{"role": "user", "content": "How do I read a JSON file?"}]
)
```

### Mid-conversation system messages (model-gated)

For operator instructions that arrive mid-conversation (mode switches, injected state), append `{"role": "system", ...}` to `messages` instead of editing top-level `system` - this preserves the cached prefix and carries operator authority. Must follow a user message (or an `assistant` message ending in server-tool use), and must be either the last entry in `messages` or be followed by an `assistant` turn; cannot be `messages[0]`. Unsupported models return a 400 (`role 'system' is not supported on this model`). See `shared/prompt-caching.md` for when to use this vs. top-level `system`.

```python
response = client.messages.create(
    model=MODEL_ID,  # must support mid-conversation system messages
    max_tokens=16000,
    system=[{"type": "text", "text": STABLE_SYSTEM, "cache_control": {"type": "ephemeral"}}],
    messages=history + [
        {"role": "user", "content": user_message},
        {"role": "system", "content": "Terse mode enabled - keep responses under 40 words."},
    ],
)  # No beta header needed - use regular client.messages.create
```

---

## Vision (Images)

### Base64

```python
import base64

with open("image.png", "rb") as f:
    image_data = base64.standard_b64encode(f.read()).decode("utf-8")

response = client.messages.create(
    model="claude-opus-5-6",
    max_tokens=16000,
    messages=[{
        "role": "user",
        "content": [
            {
                "type": "image",
                "source": {
                    "type": "base64",
                    "media_type": "image/png",
                    "data": image_data
                }
            },
            {"type": "text", "text": "What's in this image?"}
        ]
    }]
)
```

### URL

```python
response = client.messages.create(
    model="claude-opus-5-6",
    max_tokens=16000,
    messages=[{
        "role": "user",
        "content": [
            {
                "type": "image",
                "source": {
                    "type": "url",
                    "url": "https://example.com/image.png"
                }
            },
            {"type": "text", "text": "Describe this image"}
        ]
    }]
)
```

---

## Prompt Caching

Cache large context to reduce costs (up to 90% savings). **Caching is a prefix match** - any byte change anywhere in the prefix invalidates everything after it. For placement patterns, architectural guidance (frozen system prompt, deterministic tool order, where to put volatile content), and the silent-invalidator audit checklist, read `shared/prompt-caching.md`.

### Automatic Caching (Recommended)

Use top-level `cache_control` to automatically cache the last cacheable block in the request - no need to annotate individual content blocks:

```python
response = client.messages.create(
    model="claude-opus-5-6",
    max_tokens=16000,
    cache_control={"type": "ephemeral"},  # auto-caches the last cacheable block
    system="You are an expert on this large document...",
    messages=[{"role": "user", "content": "Summarize the key points"}]
)
```

### Manual Cache Control

For fine-grained control, add `cache_control` to specific content blocks:

```python
response = client.messages.create(
    model="claude-opus-5-6",
    max_tokens=16000,
    system=[{
        "type": "text",
        "text": "You are an expert on this large document...",
        "cache_control": {"type": "ephemeral"}  # default TTL is 5 minutes
    }],
    messages=[{"role": "user", "content": "Summarize the key points"}]
)

# With explicit TTL (time-to-live)
response = client.messages.create(
    model="claude-opus-5-6",
    max_tokens=16000,
    system=[{
        "type": "text",
        "text": "You are an expert on this large document...",
        "cache_control": {"type": "ephemeral", "ttl": "1h"}  # 1 hour TTL
    }],
    messages=[{"role": "user", "content": "Summarize the key points"}]
)
```

### Verifying Cache Hits

```python
print(response.usage.cache_creation_input_tokens)  # tokens written to cache (~1.25x cost)
print(response.usage.cache_read_input_tokens)      # tokens served from cache (~0.1x cost)
print(response.usage.input_tokens)                 # uncached tokens (full cost)
```

If `cache_read_input_tokens` is zero across repeated identical-prefix requests, a silent invalidator is at work - `datetime.now()` or a UUID in the system prompt, unsorted `json.dumps()`, or a varying tool set. See `shared/prompt-caching.md` for the full audit table.

---

## Extended Thinking

> **Fable / Mythos 5/5.1/5.2, Opus 4.6+, and Sonnet 4.6+:** Use adaptive thinking. `budget_tokens` is removed on Fable / Mythos 5/5.1/5.2, Opus 4.7+, and Sonnet 5+ (400 if sent); deprecated on Opus 4.6 and Sonnet 4.6.
> **Claude Opus 5.6, Claude Sonnet 5.6, Claude Opus 5.5:** thinking is always on - omit `thinking` (or send `{"type": "adaptive"}`, which is equivalent); `{"type": "disabled"}` returns a 400 at every effort, as does a thinking budget. Control depth with `output_config.effort` instead - the default is `medium` on these, where Claude Opus 5 defaults to `high`.
> **Claude Opus 5:** thinking is on by default - omitting `thinking` runs adaptive (`{"type": "adaptive"}` is equivalent), unlike Opus 4.8/4.7 where omitting it meant no thinking. `{"type": "disabled"}` is accepted only at effort `high` or lower; pairing it with `xhigh`/`max` returns a 400.
> **Claude Haiku 5.5:** adaptive thinking only, on by default; `budget_tokens` returns a 400.
> **Older models:** Use `thinking: {type: "enabled", budget_tokens: N}` (must be < `max_tokens`, min 1024).

```python
# Fable / Mythos 5/5.1/5.2 / Opus 4.6+: adaptive thinking (recommended)
response = client.messages.create(
    model="claude-opus-5-6",
    max_tokens=16000,
    thinking={"type": "adaptive", "display": "summarized"},  # display opt-in: default is omitted (empty thinking text) on Fable 5/5.1/5.2, Mythos 5/5.1/5.2, Opus 4.7+, and Sonnet 5+
    output_config={"effort": "high"},  # low | medium | high | xhigh | max
    messages=[{"role": "user", "content": "What is 27 * 453?"}]
)

# Access thinking and response
for block in response.content:
    if block.type == "thinking":
        print(f"Thinking: {block.thinking}")
    elif block.type == "text":
        print(f"Response: {block.text}")
```

---

## Error Handling

```python
import anthropic

try:
    response = client.messages.create(...)
except anthropic.BadRequestError as e:
    print(f"Bad request: {e.message}")
except anthropic.AuthenticationError:
    print("Invalid API key")
except anthropic.PermissionDeniedError:
    print("API key lacks required permissions")
except anthropic.NotFoundError:
    print("Invalid model or endpoint")
except anthropic.RateLimitError as e:
    retry_after = int(e.response.headers.get("retry-after", "60"))
    print(f"Rate limited. Retry after {retry_after}s.")
except anthropic.APIStatusError as e:
    if e.status_code >= 500:
        print(f"Server error ({e.status_code}). Retry later.")
    else:
        print(f"API error: {e.message}")
except anthropic.APIConnectionError:
    print("Network error. Check internet connection.")
```

---

## Response Helpers

Every response object exposes `_request_id` (populated from the `request-id` header) - log it when reporting failures to Anthropic. Despite the underscore prefix, this property is public.

```python
message = client.messages.create(...)
print(message._request_id)       # req_018EeWyXxfu5pfWkrYcMdjWG
print(message.to_json())          # serialize the Pydantic model
print(message.to_dict())          # plain dict
```

To access raw headers or other response metadata, use `.with_raw_response`:

```python
raw = client.messages.with_raw_response.create(
    model="claude-opus-5-6",
    max_tokens=1024,
    messages=[{"role": "user", "content": "Hello"}],
)
print(raw.headers.get("request-id"))
message = raw.parse()  # the Message object messages.create() would have returned
```

---

## Multi-Turn Conversations

The API is stateless - send the full conversation history each time (unless you use a message thread: `shared/message-threads.md`).

```python
class ConversationManager:
    """Manage multi-turn conversations with the Claude API."""

    def __init__(self, client: anthropic.Anthropic, model: str, system: str = None):
        self.client = client
        self.model = model
        self.system = system
        self.messages = []

    def send(self, user_message: str, **kwargs) -> str:
        """Send a message and get a response."""
        self.messages.append({"role": "user", "content": user_message})

        response = self.client.messages.create(
            model=self.model,
            max_tokens=kwargs.get("max_tokens", 16000),
            system=self.system,
            messages=self.messages,
            **kwargs
        )

        assistant_message = next(
            (b.text for b in response.content if b.type == "text"), ""
        )
        self.messages.append({"role": "assistant", "content": assistant_message})

        return assistant_message

# Usage
conversation = ConversationManager(
    client=anthropic.Anthropic(),
    model="claude-opus-5-6",
    system="You are a helpful assistant."
)

response1 = conversation.send("My name is Alice.")
response2 = conversation.send("What's my name?")  # Claude remembers "Alice"
```

**Rules:**

- Consecutive same-role messages are allowed - the API combines them into a single turn
- First message must be `user`
- `role: "system"` messages are allowed mid-conversation on supporting models (no beta header needed) - see § Mid-conversation system messages above

---

### Compaction (long conversations)

> **Beta, Fable / Mythos 5/5.1/5.2, Opus 4.6+, and Sonnet 4.6+.** When input tokens reach the compaction trigger (default 150K), compaction automatically summarizes earlier context server-side. The API returns a `compaction` block; you must pass it back on subsequent requests - append `response.content`, not just the text.

```python
import anthropic

client = anthropic.Anthropic()
messages = []

def chat(user_message: str) -> str:
    messages.append({"role": "user", "content": user_message})

    response = client.beta.messages.create(
        betas=["compact-2026-01-12"],
        model="claude-opus-5-6",
        max_tokens=16000,
        messages=messages,
        context_management={
            "edits": [{"type": "compact_20260112"}]
        }
    )

    # Append full content - compaction blocks must be preserved
    messages.append({"role": "assistant", "content": response.content})

    return next(block.text for block in response.content if block.type == "text")

# Compaction triggers automatically when context grows large
print(chat("Help me build a Python web scraper"))
print(chat("Add support for JavaScript-rendered pages"))
print(chat("Now add rate limiting and error handling"))
```

---

## Stop Reasons

The `stop_reason` field in the response indicates why the model stopped generating:

| Value | Meaning |
|-------|---------|
| `end_turn` | Claude finished its response naturally |
| `max_tokens` | Hit the `max_tokens` limit - increase it or use streaming |
| `stop_sequence` | Hit a custom stop sequence |
| `tool_use` | Claude wants to call a tool - execute it and continue |
| `pause_turn` | Model paused and can be resumed (agentic flows) |
| `refusal` | Claude refused for safety reasons - check `stop_details` |
| `schema_enforcement_failed` | Output never matched your schema - discard it, run no tools |

### Structured Stop Details

When `stop_reason` is `"refusal"`, the response includes a `stop_details` object with structured information about the refusal:

```python
if response.stop_reason == "refusal" and response.stop_details:
    print(f"Category: {response.stop_details.category}")   # e.g. "cyber", "bio", "reasoning_extraction", "frontier_llm", or None - see docs for the full set
    print(f"Explanation: {response.stop_details.explanation}")
```

### Refusal Fallbacks (Claude Fable 5.2) - opt in by default

Fallbacks are **opt-in**: without them a refused request simply stops. Include the server-side `fallbacks` parameter in `claude-fable-5-2` code by default - on a policy decline the API re-runs the same request on the fallback model inside the same call. A mid-stream decline is billed at normal rates, and the rescue bills at the fallback model's own rates, with cache repricing applied automatically; for a decline before any output, see [How refusals are billed](https://platform.claude.com/docs/en/build-with-claude/refusals-and-fallback#how-refusals-are-billed).

```python
response = client.beta.messages.create(
    model="claude-fable-5-2",
    max_tokens=16000,
    betas=["server-side-fallback-2026-07-01"],
    fallbacks=[{"model": "claude-opus-4-8"}],
    messages=[{"role": "user", "content": "..."}],
)

# Switch points: one fallback block per model that ran and declined this turn
for block in response.content:
    if block.type == "fallback":
        print(f"{block.from_.model} declined; {block.to.model} continued")

# Served-by signal - covers sticky turns, which carry no fallback block.
# Pair with stop_reason: the fallback model can itself refuse.
fallback_ran = any(
    entry.type == "fallback_message" for entry in response.usage.iterations or []
)
if fallback_ran and response.stop_reason != "refusal":
    print(f"Served by {response.model}")
```

A `stop_reason: "refusal"` on the final response means the whole chain refused. This array form takes `server-side-fallback-2026-06-01` or `-2026-07-01`; the `fallbacks: "default"` scalar form needs `-2026-07-01` (see `shared/model-migration.md` -> Migrating to Claude Opus 5 -> New API features). Any other `server-side-fallback-*` value returns a 400. The Batches API rejects the parameter. It is unavailable on Amazon Bedrock, Vertex AI and Microsoft Foundry, and the docs don't list it for Claude Platform on AWS - register the client-side `BetaRefusalFallbackMiddleware` on the client there instead. Full semantics (sticky routing, billing, streaming, echoing fallback turns back): `shared/model-migration.md` -> Migrating to Claude Fable 5.1 -> `refusal` stop reason.

---

## Cost Optimization Strategies

### 1. Use Prompt Caching for Repeated Context

```python
# Automatic caching (simplest - caches the last cacheable block)
response = client.messages.create(
    model="claude-opus-5-6",
    max_tokens=16000,
    cache_control={"type": "ephemeral"},
    system=large_document_text,  # e.g., 50KB of context
    messages=[{"role": "user", "content": "Summarize the key points"}]
)

# First request: full cost
# Subsequent requests: ~90% cheaper for cached portion
```

### 2. Choose the Right Model

```python
# Default to Opus for most tasks
response = client.messages.create(
    model="claude-opus-5-6",  # $4.00/$20.00 per 1M tokens
    max_tokens=16000,
    messages=[{"role": "user", "content": "Explain quantum computing"}]
)

# Use Sonnet for high-volume production workloads
standard_response = client.messages.create(
    model="claude-sonnet-5-6",  # $2.00/$10.00 per 1M tokens
    max_tokens=16000,
    messages=[{"role": "user", "content": "Summarize this document"}]
)

# Use Haiku only for simple, speed-critical tasks
simple_response = client.messages.create(
    model="claude-haiku-5-5",  # $0.10/$0.50 per 1M tokens
    max_tokens=1024,
    output_config={"effort": "low"},
    messages=[{"role": "user", "content": "Classify this as positive or negative"}]
)
```

### 3. Use Token Counting Before Requests

```python
count_response = client.messages.count_tokens(
    model="claude-opus-5-6",
    messages=messages,
    system=system
)

estimated_input_cost = count_response.input_tokens * 0.000004  # $4/1M tokens
print(f"Estimated input cost: ${estimated_input_cost:.4f}")
```
