# Message Batches API - Python

The Batches API (`POST /v1/messages/batches`) processes Messages API requests asynchronously at 50% of standard prices.

## Key Facts

- Up to 100,000 requests or 256 MB per batch
- Most batches complete within 1 hour; maximum 24 hours
- Results available for 29 days after creation
- 50% cost reduction on all token usage
- Most Messages API features supported (vision, tools, caching, etc.); a batch request can't set `stream`, `speed`, `fallbacks` or `max_tokens: 0`, or use async tools (the wait tool, or `status` on a `tool_result`)

---

## Create a Batch

```python
import anthropic
from anthropic.types.message_create_params import MessageCreateParamsNonStreaming
from anthropic.types.messages.batch_create_params import Request

client = anthropic.Anthropic()

message_batch = client.messages.batches.create(
    requests=[
        Request(
            custom_id="request-1",
            params=MessageCreateParamsNonStreaming(
                model="claude-opus-5-6",
                max_tokens=16000,
                messages=[{"role": "user", "content": "Summarize climate change impacts"}]
            )
        ),
        Request(
            custom_id="request-2",
            params=MessageCreateParamsNonStreaming(
                model="claude-opus-5-6",
                max_tokens=16000,
                messages=[{"role": "user", "content": "Explain quantum computing basics"}]
            )
        ),
    ]
)

print(f"Batch ID: {message_batch.id}")
print(f"Status: {message_batch.processing_status}")
```

---

## Poll for Completion

```python
import time

while True:
    batch = client.messages.batches.retrieve(message_batch.id)
    if batch.processing_status == "ended":
        break
    print(f"Status: {batch.processing_status}, processing: {batch.request_counts.processing}")
    time.sleep(60)

print("Batch complete!")
print(f"Succeeded: {batch.request_counts.succeeded}")
print(f"Errored: {batch.request_counts.errored}")
```

---

## Retrieve Results

> **Note:** Examples below use `match/case` syntax, requiring Python 3.10+. For earlier versions, use `if/elif` chains instead.

```python
for result in client.messages.batches.results(message_batch.id):
    match result.result.type:
        case "succeeded":
            msg = result.result.message
            text = next((b.text for b in msg.content if b.type == "text"), "")
            print(f"[{result.custom_id}] {text[:100]}")
        case "errored":
            api_error = result.result.error.error
            if api_error.type == "invalid_request_error":
                print(f"[{result.custom_id}] Validation error - fix request and retry")
            else:
                print(f"[{result.custom_id}] Server error - safe to retry")
        case "canceled":
            print(f"[{result.custom_id}] Canceled")
        case "expired":
            print(f"[{result.custom_id}] Expired - resubmit")
```

---

## Cancel a Batch

```python
cancelled = client.messages.batches.cancel(message_batch.id)
print(f"Status: {cancelled.processing_status}")  # "canceling"
```

---

## List Batches (auto-pagination)

Iterating the return value of any `list()` call auto-paginates across all pages - do not index into `.data` if you want the full set:

```python
for batch in client.messages.batches.list(limit=20):
    print(batch.id, batch.processing_status)
```

For manual control, use `first_page.has_next_page()` / `first_page.get_next_page()` / `first_page.next_page_info()`; `first_page.data` holds the current page's items and `first_page.last_id` is the cursor.

---

## Batch with Prompt Caching

```python
shared_system = [
    {"type": "text", "text": "You are a literary analyst."},
    {
        "type": "text",
        "text": large_document_text,  # Shared across all requests
        "cache_control": {"type": "ephemeral"}
    }
]

message_batch = client.messages.batches.create(
    requests=[
        Request(
            custom_id=f"analysis-{i}",
            params=MessageCreateParamsNonStreaming(
                model="claude-opus-5-6",
                max_tokens=16000,
                system=shared_system,
                messages=[{"role": "user", "content": question}]
            )
        )
        for i, question in enumerate(questions)
    ]
)
```

---

## Full End-to-End Example

```python
import anthropic
import time
from anthropic.types.message_create_params import MessageCreateParamsNonStreaming
from anthropic.types.messages.batch_create_params import Request

client = anthropic.Anthropic()

# 1. Prepare requests
items_to_classify = [
    "The product quality is excellent!",
    "Terrible customer service, never again.",
    "It's okay, nothing special.",
]

requests = [
    Request(
        custom_id=f"classify-{i}",
        params=MessageCreateParamsNonStreaming(
            model="claude-haiku-5-5",
            # Claude Haiku 5.5 thinks by default, and thinking counts toward max_tokens
            max_tokens=1024,
            output_config={"effort": "low"},
            messages=[{
                "role": "user",
                "content": f"Classify as positive/negative/neutral (one word): {text}"
            }]
        )
    )
    for i, text in enumerate(items_to_classify)
]

# 2. Create batch
batch = client.messages.batches.create(requests=requests)
print(f"Created batch: {batch.id}")

# 3. Wait for completion
while True:
    batch = client.messages.batches.retrieve(batch.id)
    if batch.processing_status == "ended":
        break
    time.sleep(10)

# 4. Collect results
results = {}
for result in client.messages.batches.results(batch.id):
    if result.result.type == "succeeded":
        msg = result.result.message
        results[result.custom_id] = next((b.text for b in msg.content if b.type == "text"), "")

for custom_id, classification in sorted(results.items()):
    print(f"{custom_id}: {classification}")
```
