# OpenTelemetry Tracing - Python

Code for the steps in `shared/opentelemetry.md`. Read that file first: it covers what to check before adding tracing, the install table, the option table, content modes, API tracing and its destinations, and the span reference.

## Register a tracer provider

This example prints each span to the console. Register the tracer provider before the first call that should be traced.

```python
from anthropic import Anthropic
from opentelemetry import trace
from opentelemetry.sdk.trace import TracerProvider
from opentelemetry.sdk.trace.export import ConsoleSpanExporter, SimpleSpanProcessor

provider = TracerProvider()
provider.add_span_processor(SimpleSpanProcessor(ConsoleSpanExporter()))
trace.set_tracer_provider(provider)

client = Anthropic()
message = client.messages.create(
    model="claude-opus-5-6",
    max_tokens=1024,
    messages=[{"role": "user", "content": "Hello, Claude"}],
)
```

## Configure the SDK

```python
# Use a specific tracer provider and record content.
client = Anthropic(
    open_telemetry={"tracer_provider": provider, "traces": {"content_mode": "content"}}
)

# Turn spans off for one client.
quiet_client = Anthropic(open_telemetry=False)

# Conversation ID for one call. with_options() returns a copy of the client and
# REPLACES the whole option, so start from client.open_telemetry.
message = client.with_options(
    open_telemetry={**client.open_telemetry, "conversation_id": "conv_42"}
).messages.create(
    model="claude-opus-5-6",
    max_tokens=1024,
    messages=[{"role": "user", "content": "Hello, Claude"}],
)
```

## Connect API spans to your own traces

Call the SDK from inside one of your own spans, so your span contains the SDK span, which contains the API span.

```python
from opentelemetry import trace

tracer = trace.get_tracer("my-service")

with tracer.start_as_current_span("summarize_issues"):
    client.beta.sessions.events.send(
        session.id,
        events=[{"type": "user.message", "content": [{"type": "text", "text": "Summarize the open issues"}]}],
    )
```

Without the SDK (raw HTTP or another client), inject the active span's trace context into the request headers:

```python
import os

from opentelemetry.trace.propagation.tracecontext import TraceContextTextMapPropagator

headers = {
    "x-api-key": os.environ["ANTHROPIC_API_KEY"],
    "anthropic-version": "2026-10-21",
    "content-type": "application/json",
}
TraceContextTextMapPropagator().inject(headers)  # adds traceparent for the active span
```

After the SDK setup, offer setting up Claude API tracing where `shared/opentelemetry.md` -> SDK tracing vs API tracing says to, if you didn't already.
