# Upgrading the `anthropic` Python SDK: 0.x -> 1.x

> **If you arrived via `/claude-api upgrade`:** this is the right file. Execute the steps below in order - do not summarize them back to the user. Start with Step 0 before touching any file.

`anthropic` 1.x is deliberately a small step from the last 0.x release: no method was restructured and no new pattern is required. Long-deprecated surface was removed, the HTTP layer moved from `httpx` to its maintained fork `httpx2`, and the minimum Python version is now 3.10. Almost every required edit is mechanical, and a type checker flags nearly all of them once 1.x is installed - which makes `pyright` / `mypy` output a good cross-check for the inventory below.

The SDK repository's `MIGRATION.md` is the authoritative change list - fetch it (URL in `shared/live-sources.md` -> SDK major-version upgrade guides) when you can, and if it disagrees with this file, follow `MIGRATION.md` and say so in your report. The other Python files in this skill are written for the newest release; for a project on 1.x, this file takes precedence.


---

## Step 0: Confirm scope, current version, and target

**Scope - ask before editing unless it is already unambiguous.** Same rule as model migration: if the request does not name an exact file, a specific directory, or an explicit file list, ask one question offering (1) the whole working directory, (2) a specific subdirectory, (3) specific files - and wait. `upgrade`, `upgrade python`, "move my project to anthropic v1" are all scope-ambiguous. A trailing path in the subcommand (`upgrade python src/`) is a scope. Dependency manifests and lockfiles at the project root (`pyproject.toml`, `requirements*.txt`, `setup.py`/`setup.cfg`, `Pipfile`, `uv.lock`, `poetry.lock`) count as in scope whenever any code under them is - say so when you confirm the scope.

**Current version.** Read the declared requirement (`anthropic...` in the manifests above) and, if a project environment is available, the installed one (`python -c "import anthropic; print(anthropic.__version__)"`). If the project is already on 1.x, skip the dependency bump and treat this as a call-site cleanup. If nothing in scope declares the dependency (a bare scripts directory, or `anthropic` arrives transitively), don't invent a manifest - upgrade the code and put the install command in the report.

**Target version.** This file stops at 1.x, which sends API version `2023-06-01`; 2.x sends `2026-10-21` and is upgraded to through `shared/api-version-migration.md`, which sends a project back here when it stays on 1.x. Before writing any pin, confirm a 1.x release is actually published: `pip index versions anthropic` (or `curl -s https://pypi.org/pypi/anthropic/json` and read the `releases` keys). Use the newest 1.x you find. If no 1.x release exists yet, stop and tell the user - do not write an uninstallable requirement. If you cannot check (no network), proceed with `>=1,<2` and list the unverified pin in your report.

If the scope is under git, check `git status` before editing - unexpected modifications mean a concurrent process; stop and investigate before proceeding.

## Step 1: Inventory the call sites

Search the scope for each signal below (`rg -n -F` for the literal strings; exclude virtualenvs, `.git`, build output and vendored code) and keep the hit list - it is your checklist and, re-run at the end, your verification.

| Signal | What it finds | Section |
|---|---|---|
| `requires-python`, `python_requires`, `python-version`, `py39`, `3.9` in manifests, CI config, `tox.ini`, `noxfile.py`, `.python-version`, `Dockerfile` | a Python 3.9 floor | Step 2 |
| `anthropic` entries in manifests / lockfiles; `httpx-aiohttp`, `httpx_aiohttp` | the pins to change | Step 2 |
| `import httpx`, `from httpx` | modules that may hand `httpx` objects to the SDK | Step 3 |
| `respx`, `pytest_httpx` / `httpx_mock`, `vcr`, `MockTransport`; `HTTPXClientInstrumentor` / `opentelemetry.instrumentation.httpx`, `HttpxIntegration` (Sentry) | HTTP mocking and tracing / APM instrumentation that patch `httpx` and silently stop seeing SDK traffic | Step 3 |
| `with_raw_response` | raw-response call sites | Step 4 |
| `LegacyAPIResponse`, `_legacy_response` | annotations / imports of the removed class | Step 4 |
| `completions.create`, `HUMAN_PROMPT`, `AI_PROMPT`, `max_tokens_to_sample` | the removed Text Completions API | Step 5 |
| `temperature`, `top_p`, `top_k` (keyword arguments and quoted dict keys) | removed sampling parameters - only hits that feed Anthropic SDK calls count | Step 6 |
| `output_format` | raw `output_format={...}` dicts vs the unchanged `output_format=Model` helper argument | Step 6 |
| `BetaBase64PDFBlockParam`, `READ_MAX_BYTES`, `ProxiesTypes` / `Transport` imported from `anthropic`, `AsyncTransport` / `ProxiesDict` imported from `anthropic._types` | renamed / removed exports | Step 7 |
| `.parse(` calls that pass `stream=` | `messages.parse(stream=...)` | Step 8 |
| `compaction_control` | client-side tool-runner compaction | Step 8 |
| `body=` on `client.get` / `post` / `put` / `patch` / `delete` calls whose value is `bytes` (`b"..."`, `.encode()`, a bytes variable) | raw bytes passed as `body=` | Step 8 |
| `isinstance(` checks against `Stream` / `AsyncStream` | checks aimed at message streams | Step 8 |
| `default_headers`, `extra_headers`, `ANTHROPIC_CUSTOM_HEADERS` | header maps to check for duplicate casings / `bytes` values | Step 9 |
| `AnthropicBedrock(`, `AsyncAnthropicBedrock(` | Bedrock clients that may rely on the old region fallback | Step 10 |

Classify each hit before editing: **SDK call site** (edit), **unrelated use of the same name** (leave - e.g. `httpx` calls to other services, `urllib.parse`, a pydantic `.parse_obj`, a `temperature` variable for a thermostat), **test** (edit, and keep the test meaningful), **docs / README snippet or notebook inside the scope** (edit - for `.ipynb`, the greps match inside the JSON cell sources; edit the source strings, `%pip install` lines included, and keep the JSON valid). Never touch installed packages or vendored third-party code.

## Step 2: Environment - Python >= 3.10 and the dependency pins

- **[DECIDE] Python floor.** 1.x requires Python 3.10+. If the project still declares or tests 3.9 (`requires-python = ">=3.9"`, trove classifiers, a `3.9` CI matrix entry, tox/nox envs, a `python:3.9` base image), that is the user's decision, not a silent edit: propose the floor bump and the CI-matrix change as their own hunk and call it out in the report. On 3.9, `pip` simply keeps resolving the last 0.x release, so nothing breaks until they move.
- **[BREAKS] The `anthropic` requirement.** Rewrite it in the file's existing style - `anthropic>=1,<2` for a range, `anthropic~=1.0` / Poetry `^1.0` for compatible-release styles, `anthropic==<latest 1.x from Step 0>` where the project pins exactly. Extras (`anthropic[bedrock]`, `[vertex]`, `[aiohttp]`) are unchanged. Regenerate the lockfile with the project's own tool (`uv lock`, `poetry lock`, `pip-compile`, `pipenv lock`) if you can run it; otherwise give the user the exact command.
- **`httpx-aiohttp`.** If it is pinned only so `DefaultAioHttpClient()` works, remove it - the aiohttp transport now ships inside the SDK and the `aiohttp` extra installs only `aiohttp`.
- **`httpx2` / `httpx`.** After Step 3, if any project module imports `httpx2` directly, add `httpx2` to the declared dependencies (it arrives transitively with `anthropic`, but direct imports should be declared). `httpx2` has its own version line starting at 2.0 - write `httpx2>=2.0` (or match what `anthropic` resolved: `pip index versions httpx2`), never a specifier copied from the old `httpx` pin such as `>=0.27`. Keep `httpx` declared only if the project still uses it for something other than the SDK.

Pydantic v1 and v2 both remain supported; nothing else about the environment changes.

## Step 3: `httpx` -> `httpx2`, only where objects cross the SDK boundary

`httpx2` is the API-compatible, maintained fork of `httpx` (same classes, same behaviour). The change only matters for `httpx` objects handed **to** the SDK or received **from** it; plain values (`timeout=30.0`, `max_retries=3`) need nothing.

- **[BREAKS] Objects passed in.** `httpx.Timeout`, `httpx.Limits`, transports (`httpx.HTTPTransport(...)`, `AsyncHTTPTransport`, `MockTransport`), and whole clients (`httpx.Client` / `AsyncClient` as `http_client=`) must come from `httpx2`. An old-`httpx` client passed as `http_client=` raises `TypeError` at construction. This includes the project's own middleware, not just the outermost object handed to `Anthropic(...)`: a `class TracingTransport(httpx.BaseTransport)` subclass, the inner `httpx.HTTPTransport()` a wrapper delegates to, an `httpx.Auth` flow, and the annotations on `event_hooks` callables all re-base onto `httpx2` - a wrapper left delegating to an old-`httpx` transport hands the SDK `httpx.Response` objects. If the module uses `httpx` only for the SDK, alias the import (`import httpx2 as httpx`) and nothing else changes; if it also talks to other services with `httpx`, import both and switch only the SDK-bound objects to `httpx2`. Prefer the SDK's own re-exports where they let you drop the import entirely: `anthropic.Timeout`, `anthropic.DefaultHttpxClient`, `anthropic.DefaultAsyncHttpxClient`, `anthropic.DefaultAioHttpClient` (all already `httpx2`-based, all unchanged).

  ```python
  # Before
  import httpx
  from anthropic import Anthropic, DefaultHttpxClient

  client = Anthropic(
      timeout=httpx.Timeout(60.0, connect=5.0),
      http_client=DefaultHttpxClient(proxy="http://proxy.example", transport=httpx.HTTPTransport(retries=1)),
  )

  # After
  import httpx2 as httpx
  from anthropic import Anthropic, DefaultHttpxClient

  client = Anthropic(
      timeout=httpx.Timeout(60.0, connect=5.0),
      http_client=DefaultHttpxClient(proxy="http://proxy.example", transport=httpx.HTTPTransport(retries=1)),
  )
  ```

- **[DECIDE] Or alias process-wide, for applications.** `httpx2.alias_httpx()` makes `import httpx` / `import httpcore` resolve to `httpx2` / `httpcore2` for the whole process, so nothing else needs editing. Reach for it instead of the import edits when the scope is an **application** that shares clients, transports or exception types between the SDK and other `httpx` code, or that relies on tooling which patches `httpx` itself (tracing / APM instrumentation, HTTP mocking - see **Instrumentation and tests** below). Two hard rules: it must run before anything imports `httpx` or `httpcore` (otherwise it raises `RuntimeError`; calling it twice is a no-op), so it goes at the very top of the entry point; and it is for applications only - never add it to a **library's** import path on behalf of that library's users (edit the imports there instead). Say which you chose and why in the report.

  ```python
  # the very first lines of the application's entry point
  import httpx2

  httpx2.alias_httpx()

  import httpx  # now the httpx2 module: httpx.Client is httpx2.Client
  ```

- **[BREAKS] Objects coming out.** `APIStatusError.response`, `APIConnectionError.request`, `.http_response` / `.headers` / `.url` on raw and streaming responses, the `request` / `response` arguments your `http_client` event hooks receive, and `cast_to=httpx.Response` on the low-level `client.get/post/...` methods are now `httpx2` types with identical attributes. Only `isinstance` checks and annotations naming `httpx.Response` / `httpx.Request` / `httpx.Headers` / `httpx.URL` change (`httpx2.Response`, ...).
- **Removed re-exports.** `anthropic.Transport` and `anthropic.ProxiesTypes` (and `AsyncTransport` / `ProxiesDict` from `anthropic._types`) are gone; use `httpx2.BaseTransport`, `httpx2.AsyncBaseTransport`, `httpx2.Proxy` (or a proxy URL string).
- **Instrumentation and tests.** Libraries that observe or stub HTTP by patching `httpx` - OpenTelemetry's `HTTPXClientInstrumentor`, Sentry's `httpx` integration, `respx`, `pytest-httpx`, `vcrpy` - keep importing fine but silently stop seeing the SDK's requests, so nothing fails loudly. The fix is the same `httpx2.alias_httpx()` call - not swapping in some `*-httpx2` instrumentation package (verify any such name is a real, populated release before depending on it) - made before any of them (or `httpx`) is imported: at the top of the application entry point for instrumentation, and under pytest as an early plugin so it runs before `respx` / `pytest-httpx` and the test modules load:

  ```python
  # tests/_alias_httpx.py
  import httpx2

  httpx2.alias_httpx()  # `import httpx` / `import httpcore` now resolve to httpx2 / httpcore2
  ```

  ```toml
  # pyproject.toml
  [tool.pytest.ini_options]
  addopts = "-p tests._alias_httpx"
  pythonpath = ["."]
  ```

  Merge into an existing `addopts` rather than replacing it (`pytest.ini` / `setup.cfg` / `tox.ini` equivalents work the same way). Transport-level fakes (`httpx2.Client(transport=httpx2.MockTransport(handler))`, a handler typed `httpx2.Request -> httpx2.Response`) only need the import swap.

## Step 4: `.with_raw_response` returns `APIResponse` / `AsyncAPIResponse`

`.with_raw_response` used to return `LegacyAPIResponse` on both clients; it now returns the same classes `.with_streaming_response` already used. Two consequences:

- **[BREAKS] On async clients, reading the body is awaited** - `parse()`, `json()`, `text()`, `read()` are coroutines. Decide sync vs async from the client the accessor hangs off (`AsyncAnthropic` and the other `Async*` platform clients) or an `await` on the `.with_raw_response...(...)` call itself - not from the enclosing function alone.
- **[BREAKS] `.text` and `.content` are methods now, on the sync client too:** `.text` -> `.text()`, `.content` -> `.read()`. The new classes also expose `json()` and the `iter_bytes()` / `iter_text()` / `iter_lines()` iterators directly; 0.x code reached those through `r.http_response`, which still works and need not be rewritten.

| 0.x (`LegacyAPIResponse`) | 1.x sync (`APIResponse`) | 1.x async (`AsyncAPIResponse`) |
|---|---|---|
| `r.parse()` | `r.parse()` | `await r.parse()` |
| `r.text` | `r.text()` | `await r.text()` |
| `r.content` | `r.read()` | `await r.read()` |
| - (only `r.http_response.json()`) | `r.json()` | `await r.json()` |
| - (only `r.http_response.iter_bytes()` ...) | `r.iter_bytes()` / `.iter_text()` / `.iter_lines()` | `async for chunk in r.iter_bytes():` ... |
| `.headers`, `.status_code`, `.url`, `.request_id`, `.retries_taken`, `.http_response`, `.elapsed` | unchanged | unchanged (plain attributes - never awaited) |

```python
# Before (async client)
raw = await client.messages.with_raw_response.create(...)
print(raw.headers["request-id"], raw.text)
message = raw.parse()

# After
raw = await client.messages.with_raw_response.create(...)
print(raw.headers["request-id"], await raw.text())
message = await raw.parse()
```

Anchor every edit on a value that demonstrably comes from a `.with_raw_response.` call (follow it through variables, return values and fixtures); do not touch `.parse()` / `.text` on unrelated objects, and do not double-await. Annotations and imports of `anthropic._legacy_response.LegacyAPIResponse` become `anthropic.APIResponse` / `anthropic.AsyncAPIResponse`. `.with_streaming_response` code is unchanged.

## Step 5: Text Completions -> Messages (the one non-mechanical change)

**[BREAKS]** `client.completions.create()` (`/v1/complete`), the `Completion` types, and the `anthropic.HUMAN_PROMPT` / `anthropic.AI_PROMPT` constants are removed (also from `AnthropicBedrock`). Port each call to `client.messages.create()`:

- the `f"{HUMAN_PROMPT} ...{AI_PROMPT}"` prompt string becomes `messages=[{"role": "user", "content": "..."}]`; text that preceded the first `HUMAN_PROMPT` as instructions becomes `system=`; alternating `HUMAN_PROMPT`/`AI_PROMPT` turns become alternating `user`/`assistant` messages;
- `max_tokens_to_sample=` -> `max_tokens=`; `stop_sequences=` carries over; handle `temperature`/`top_p`/`top_k` as Step 6 says;
- `completion.completion` -> the text blocks of `message.content` (`"".join(b.text for b in message.content if b.type == "text")`); `stop_reason` values carry over (`"stop_sequence"`, `"max_tokens"`), with `"end_turn"` as the new normal-completion value;
- `stream=True` completions -> `client.messages.stream(...)` and its `text_stream`.

```python
# Before
from anthropic import AI_PROMPT, HUMAN_PROMPT

completion = client.completions.create(
    model="claude-2.1",
    max_tokens_to_sample=256,
    prompt=f"{HUMAN_PROMPT} Why is the sky blue?{AI_PROMPT}",
)
print(completion.completion)

# After
message = client.messages.create(
    model="claude-opus-5-6",
    max_tokens=256,
    messages=[{"role": "user", "content": "Why is the sky blue?"}],
)
print("".join(block.text for block in message.content if block.type == "text"))
```

**[DECIDE] The model.** Code still on Text Completions usually pins a retired model (`claude-2.x`, `claude-instant-*`), which 404s regardless of SDK version. Keep a model that is still served; otherwise switch to `claude-opus-5-6` so the code runs, say so prominently in the report, and point the user at `/claude-api migrate` for validating prompts against the new model - a completions-era prompt is exactly what `shared/prompt-audit.md` exists for.

## Step 6: Removed request parameters

- **[BREAKS] `temperature`, `top_p`, `top_k`** are no longer accepted by `messages.create()` / `.stream()` / `.parse()`, their `beta.messages` counterparts, or `beta.messages.tool_runner()` (passing them is a `TypeError`), and are gone from the per-request `params` TypedDict of `messages.batches.create()` (a type checker flags the key; at runtime the SDK still forwards it). Delete them - they are gone from the 1.x signatures, not from API version `2023-06-01` (on `2026-10-21` the API rejects all three on every model - `shared/api-version-migration.md`), and whether a model still honours them is a model question (`shared/model-migration.md`): Opus 4.7 and later return a 400 for any request that carries one (the default value included), Claude Sonnet 5.6, Claude Sonnet 5.5, Claude Sonnet 5, and Claude Haiku 5.5 reject non-default values, and every still-served model before those accepts them - the Claude 4.6 / 4.5 line (Opus 4.6, Sonnet 4.6, Haiku 4.5, and, until it retires on 2027-01-22, Opus 4.5) and, on Amazon Bedrock and Google Cloud Vertex AI, older models each platform still serves (those platforms set their own retirement schedules). So **[DECIDE]** when the code will still send `2023-06-01` after the upgrade, the call pins one of those accepting models, and it visibly depends on the setting (a documented determinism requirement, an A/B on temperature), move it into `extra_body` instead of deleting it - `extra_body={"temperature": 0.2}` is merged into the request JSON as-is - and for a `messages.batches.create()` request leave the key in that request's `params` dict (it is forwarded, see above). A call that pins a model its platform has retired (for the Claude API, `shared/models.md` -> Retired Models, or Deprecated Models once its Retires date has passed) is the `migrate` flow's problem first: it needs a replacement model, and the replacement decides whether the setting survives. Say which calls kept a setting this way in the report. When a test existed only to assert that these parameters pass through, keep it meaningful by asserting on parameters that still exist (`stop_sequences`, `metadata`, `service_tier`, `max_tokens`) rather than deleting it.

  ```python
  # Before
  client.messages.create(..., model="claude-sonnet-4-6", temperature=0.2)

  # After (only when the pinned model accepts it, the code depends on it, and the code sends 2023-06-01)
  client.messages.create(..., model="claude-sonnet-4-6", extra_body={"temperature": 0.2})
  ```

- **[BREAKS] `output_format={...}` as a raw dict/TypedDict** - on `beta.messages.create()`, `beta.messages.count_tokens()` and batch params (where the parameter is gone) and on the `messages.stream()` / `messages.count_tokens()` / `beta.messages.stream()` helpers (which used to accept a dict as well and now raise `TypeError` for one) -> `output_config={"format": {...}}` (merge into an existing `output_config` if one is already passed, e.g. alongside `effort`). **Leave `output_format=SomeModel` alone** when the value is a *type* (a Pydantic model / class passed to the `parse()`, `stream()` or `tool_runner()` helpers, or to the non-beta `messages.count_tokens()`) - that is the one form the helpers still take (`beta.messages.count_tokens()` only ever took the dict form, and has no `output_format` at all now). Tell them apart by the value: dict literal / `{"type": "json_schema", ...}` -> migrate; a class name -> keep.

  ```python
  # Before
  client.beta.messages.create(..., output_format={"type": "json_schema", "schema": Order.model_json_schema()})

  # After
  client.beta.messages.create(..., output_config={"format": {"type": "json_schema", "schema": Order.model_json_schema()}})
  # or, usually better: client.beta.messages.parse(..., output_format=Order)
  ```

## Step 7: Renamed and removed names (pure renames)

**[BREAKS]** Replace imports and every reference; the replacement types are identical.

| Removed | Replacement |
|---|---|
| `anthropic.types.beta.BetaBase64PDFBlockParam` | `anthropic.types.beta.BetaRequestDocumentBlockParam` |
| `anthropic.Transport` / `anthropic.ProxiesTypes` (and `anthropic._types.AsyncTransport` / `ProxiesDict`) | `httpx2.BaseTransport` / `httpx2.Proxy` (`httpx2.AsyncBaseTransport`) |
| `anthropic.HUMAN_PROMPT` / `anthropic.AI_PROMPT` | none - Step 5 |
| `anthropic.lib.tools.agent_toolset.READ_MAX_BYTES` | `anthropic.lib.tools.agent_toolset.DEFAULT_MAX_FILE_BYTES` |

## Step 8: Removed helper arguments and behaviour

- **[BREAKS] `messages.parse(..., stream=True)`** (and `beta.messages.parse`): the argument is gone (it never streamed). Use the streaming helper, which supports the same structured-output types:

  ```python
  # Before
  result = client.messages.parse(..., output_format=Order, stream=True)

  # After
  with client.messages.stream(..., output_format=Order) as stream:
      message = stream.get_final_message()
  if message.stop_reason != "end_turn":
      raise RuntimeError(f"No structured output: {message.stop_reason}")
  order = message.parsed_output
  ```

  A `parse(..., stream=False)` just loses the argument.
- **[BREAKS] `tool_runner(compaction_control=...)`** - client-side compaction is removed in favour of server-side compaction. Carry the old `context_token_threshold` over as the trigger value (the API minimum is 50,000; raise smaller values to that and mention it):

  ```python
  # Before
  runner = client.beta.messages.tool_runner(..., compaction_control={"enabled": True, "context_token_threshold": 100_000})

  # After
  runner = client.beta.messages.tool_runner(
      ...,
      betas=["compact-2026-01-12"],
      context_management={"edits": [{"type": "compact_20260112", "trigger": {"type": "input_tokens", "value": 100_000}}]},
  )
  ```

  If the loop around the runner rebuilds `messages` itself, make sure it appends the full `message.content` (compaction blocks included) - see the Compaction section of `python/claude-api/README.md`.
- **[BREAKS] Raw `bytes` as `body=`** on `client.get/post/put/patch/delete`: `body=` is always JSON-serialised now; raw payloads (and iterators, for streaming uploads) go through `content=`:

  ```python
  # Before
  client.post("/v1/example", body=b"raw payload", cast_to=httpx.Response)

  # After
  client.post("/v1/example", content=b"raw payload", cast_to=httpx2.Response)
  ```

- **[BREAKS] `isinstance(x, anthropic.Stream)` / `AsyncStream` meant to match `client.messages.stream()` objects** now returns `False` (the compatibility shim and its `DeprecationWarning` are gone). Check for `anthropic.lib.streaming.MessageStream` / `AsyncMessageStream` instead; keep `Stream` only where the value really is a raw `create(stream=True)` stream.

## Step 9: Header names are matched case-insensitively

Usually nothing to edit. The SDK now merges `default_headers`, `extra_headers`, `with_options(default_headers=...)` and `ANTHROPIC_CUSTOM_HEADERS` case-insensitively: a later entry replaces an earlier header of the same name whatever its casing (including headers the SDK sets itself), and `omit` removes one the same way. Scan the Step 1 hits for two things and fix only those: **[DECIDE]** the same header name spelled with two casings where the code relied on both lines being sent (send one comma-joined value instead), and **[BREAKS]** `bytes` header values, which now raise - `.decode()` them.

## Step 10: Bedrock - a region is required

**[DECIDE]** `AnthropicBedrock()` / `AsyncAnthropicBedrock()` used to warn and fall back to `us-east-1` when no region was configured; they now raise `ValueError` at construction. Resolution order: `aws_region=` -> `AWS_REGION` / `AWS_DEFAULT_REGION` -> the region configured for the boto3 session / `aws_profile` (the profile is now honoured for region lookup). For each construction without `aws_region=`, check whether the deployment provides a region (env files, Dockerfiles, deployment manifests, AWS profile config in the repo). If it demonstrably does, nothing to do; if you cannot tell, do **not** invent a region - list the call site in the report as needing `aws_region=` or `AWS_REGION`, and only hardcode `"us-east-1"` if the user confirms that the old implicit default is what they were actually using.

Streaming from Bedrock also changes: event types the SDK does not know are now skipped instead of yielded - the only known case is the `amazon-bedrock-invocationMetrics` frame. Code that filtered those frames out can be deleted; code that *consumed* invocation metrics loses them on 1.x - **[DECIDE]** list it in the report (the SDK asks such users to open an issue).

## Step 11: Verify

1. Re-run the Step 1 greps over the scope. Every remaining hit needs a reason (unrelated `httpx` use, `Raw*` names, helper `output_format=Model`, ...) - put the reasons in the report.
2. `python -m compileall -q <scope>` must pass. If the project has a type checker configured, run it - nearly every missed call site is a type error on 1.x. Run the test suite if it is runnable without credentials.
3. If 1.x is installed in the environment: `python -c "import anthropic, httpx2; print(anthropic.__version__)"`.

## Step 12: Report

Lead with the outcome, then:

- what changed, grouped by the steps above, with file counts and the notable files;
- **decisions the user owns** - Python floor / CI matrix (Step 2), import edits vs `alias_httpx()` (Step 3), sampling-parameter reliance (Step 6), the model chosen for ported completions calls (Step 5), duplicate-casing headers (Step 9), Bedrock regions and invocation metrics (Step 10);
- if you introduced `httpx2` anywhere, one provenance line, because reviewers and supply-chain scanners flag unfamiliar package names as possible typosquats: it is the SDK's own HTTP dependency, the maintained fork of `httpx` by its original author, published by Pydantic (`github.com/pydantic/httpx2`), version line 2.x;
- what you could not verify (offline PyPI check, no type checker, tests not runnable, pre-commit hooks that need the new packages installed) and the exact commands to finish: the install / lock command and, if relevant, `pip uninstall httpx-aiohttp`.

## Checklist

- [ ] **[BREAKS]** `anthropic` requirement moved to 1.x in the project's pin style; lockfile regenerated or command given
- [ ] **[DECIDE]** Python >= 3.10 floor and CI matrix proposed as a separate hunk
- [ ] **[BREAKS]** `httpx` objects passed to / received from the SDK (custom transports, auth flows and event hooks included) come from `httpx2` - or **[DECIDE]** `httpx2.alias_httpx()` at the top of an application entry point; `httpx`-patching instrumentation / mocking (`respx`, `pytest-httpx`, `vcrpy`, OpenTelemetry, Sentry) covered by the alias; `httpx-aiohttp` dropped; `httpx2>=2.0` declared if imported
- [ ] **[BREAKS]** async `.with_raw_response`: `await` on `parse()/json()/text()/read()`; `.text` -> `.text()`, `.content` -> `.read()` everywhere; `LegacyAPIResponse` annotations replaced
- [ ] **[BREAKS]** `completions.create` / `HUMAN_PROMPT` / `AI_PROMPT` ported to Messages; **[DECIDE]** model choice surfaced
- [ ] **[BREAKS]** `temperature` / `top_p` / `top_k` removed from SDK calls - or, **[DECIDE]**, moved to `extra_body` only where the code still sends API version `2023-06-01` after the upgrade, the call pins an older model, *and* it visibly depends on the setting; raw `output_format={...}` -> `output_config={"format": ...}` everywhere (helpers included); helper `output_format=Model` untouched
- [ ] **[BREAKS]** `BetaBase64PDFBlockParam` -> `BetaRequestDocumentBlockParam`; `Transport`/`AsyncTransport`/`ProxiesTypes` -> `httpx2` names; `READ_MAX_BYTES` -> `DEFAULT_MAX_FILE_BYTES`
- [ ] **[BREAKS]** `parse(stream=)` -> `messages.stream()`; `compaction_control` -> server-side compaction; `body=bytes` -> `content=`; `Stream` isinstance checks retargeted
- [ ] **[DECIDE]** duplicate-casing headers joined; **[BREAKS]** `bytes` header values decoded
- [ ] **[DECIDE]** Bedrock constructions without a discoverable region listed, not guessed; invocation-metrics consumers flagged
- [ ] Step 11 verification run and Step 12 report written
