# Streaming - Python

## Quick Start

```python
with client.messages.stream(
    model="claude-opus-5-6",
    max_tokens=64000,
    messages=[{"role": "user", "content": "Write a story"}]
) as stream:
    for text in stream.text_stream:
        print(text, end="", flush=True)
```

### Async

```python
async with async_client.messages.stream(
    model="claude-opus-5-6",
    max_tokens=64000,
    messages=[{"role": "user", "content": "Write a story"}]
) as stream:
    async for text in stream.text_stream:
        print(text, end="", flush=True)
```

### Low-level: `stream=True`

`messages.stream()` (above) is the recommended helper - it accumulates state and exposes `text_stream` / `get_final_message()`. If you only need the raw event iterator and want lower memory use, pass `stream=True` to `messages.create()` instead:

```python
for event in client.messages.create(
    model="claude-opus-5-6",
    max_tokens=64000,
    messages=[{"role": "user", "content": "Write a story"}],
    stream=True,
):
    print(event.type)
```

No final-message accumulation is done for you in this form.

---

## Handling Different Content Types

Claude may return text, thinking blocks, or tool use. Handle each appropriately:

> **Fable / Mythos 5/5.1/5.2 / Opus 4.6+ / Sonnet 4.6+:** Use `thinking: {type: "adaptive"}`. On Opus 5+ and Sonnet 5+ adaptive is also what you get by omitting `thinking` entirely (Claude Opus 5.6, Claude Sonnet 5.6, and Claude Opus 5.5 accept no other setting - `disabled` and `budget_tokens` both 400). On older models, use `thinking: {type: "enabled", budget_tokens: N}` instead. On Claude Opus 5.6 and Claude Sonnet 5.6 a summary arrives only when its thinking block finishes.

```python
with client.messages.stream(
    model="claude-opus-5-6",
    max_tokens=64000,
    thinking={"type": "adaptive", "display": "summarized"},  # display opt-in: default is omitted (empty thinking text) on Fable 5/5.1/5.2, Mythos 5/5.1/5.2, Opus 4.7+, and Sonnet 5+
    messages=[{"role": "user", "content": "Analyze this problem"}]
) as stream:
    for event in stream:
        if event.type == "content_block_start":
            if event.content_block.type == "thinking":
                print("\n[Thinking...]")
            elif event.content_block.type == "text":
                print("\n[Response:]")

        elif event.type == "content_block_delta":
            if event.delta.type == "thinking_delta":
                print(event.delta.thinking, end="", flush=True)
            elif event.delta.type == "text_delta":
                print(event.delta.text, end="", flush=True)
```

---

## Streaming with Tool Use

The Python tool runner supports streaming: pass `stream=True` to `client.beta.messages.tool_runner(...)` and each iteration yields a stream you consume event-by-event, with `get_final_message()` for the accumulated message per turn (see `shared/tool-use-concepts.md` -> Tool Runner vs Manual Loop). Declare tool-runner tools with `@beta_tool(eager_input_streaming=True)` so their inputs stream as they are generated (default rule: `shared/tool-use-concepts.md` -> Eager input streaming). The runner never calls your function on unparseable input; the `ValueError` surfaces while you iterate the per-turn stream, so wrap the `for ... in runner` loop and, on failure, restart a new runner from a history you mirror while iterating, in this order for each yielded stream: take `message = stream.get_final_message()`, append it (the assistant turn), then check its `stop_reason` - on anything but `tool_use` or `pause_turn`, stop right there and never call `generate_tool_call_response()` for that turn (it executes the tools) - and only for a turn that continues append `runner.generate_tool_call_response()` (the matching `tool_result` user turn) when it is not `None` (a paused turn has none). The Python runner exposes no `params` read, a consumed runner cannot be iterated again, and a history missing the tool-result half of a continued turn is rejected by the API. From `anthropic` 1.1.0 the runner resumes `pause_turn` itself (earlier releases: `tool-use.md` -> Server tools with the tool runner); a truncated text answer is simply the final message.

Use the manual-loop pattern below only when you're not using the tool runner and need per-token streaming with tools. Set `eager_input_streaming: True` on each user-defined tool. With eager streaming the server no longer validates the input: the Python SDK's tolerant parser returns a partial object for a truncated input (check `stop_reason == "max_tokens"`) and can return a silently truncated one for malformed JSON (validate the parsed input before running the tool); only JSON it cannot parse at all raises `ValueError` **from the stream iterator**, so that guard wraps the stream, not the final-message read. Schema validation is not path validation: the model-supplied `path` is untrusted output, so confine it to a project root before writing (`shared/tool-use-concepts.md` -> the text-editor security note):

```python
import json
from pathlib import Path

ROOT = Path.cwd().resolve()

tools = [
    {
        "name": "write_file",
        "description": "Write text to a file at the given path",
        "eager_input_streaming": True,  # stream large inputs as generated
        "input_schema": {
            "type": "object",
            "properties": {
                "path": {"type": "string"},
                "contents": {"type": "string"},
            },
            "required": ["path", "contents"],
        },
    }
]

messages = [{"role": "user", "content": task}]
json_retries = 0

while True:
    try:
        with client.messages.stream(
            model="claude-opus-5-6",
            max_tokens=64000,
            tools=tools,
            messages=messages,
        ) as stream:
            for event in stream:
                if event.type == "text":
                    print(event.text, end="", flush=True)
                elif event.type == "input_json":
                    # Tool input fragment - arrives immediately with eager streaming
                    print(event.partial_json, end="", flush=True)
            response = stream.get_final_message()
        json_retries = 0  # the cap is on consecutive failures of one turn
    except ValueError:
        # JSON the SDK could not parse at all. It raised before the tool_use
        # block completed, so there is no tool_use_id to answer; re-issue the
        # turn (bounded). API errors are not ValueError and propagate.
        json_retries += 1
        if json_retries > 2:
            raise
        continue

    # Server-side tool hit its iteration limit: append the turn and re-send
    if response.stop_reason == "pause_turn":
        messages.append({"role": "assistant", "content": response.content})
        continue

    if response.stop_reason == "schema_enforcement_failed":
        raise RuntimeError("output never matched the schema")

    tool_uses = [b for b in response.content if b.type == "tool_use"]
    if response.stop_reason in ("end_turn", "refusal") or not tool_uses:
        # end_turn, a text-only answer, or a refusal (which can cut a
        # tool_use off mid-input): nothing to run
        break
    if response.stop_reason == "max_tokens":
        # A truncated tool input parses as a valid partial object; don't run it.
        raise RuntimeError("tool input truncated; retry with a higher max_tokens")
    if response.stop_reason != "tool_use":
        raise RuntimeError(f"stopped early: {response.stop_reason}")

    # The SDK's tolerant parser can return a silently truncated or mistyped
    # input (for example at an unescaped inner quote), so validate first.
    tool_results = []
    for block in tool_uses:
        args = block.input
        if not (isinstance(args, dict) and isinstance(args.get("path"), str)
                and isinstance(args.get("contents"), str)):
            tool_results.append({"type": "tool_result", "tool_use_id": block.id, "is_error": True,
                                 "content": json.dumps({"INVALID_JSON": json.dumps(args)})})
            continue
        # `path` is untrusted model output: resolve it and reject anything that
        # escapes the project root (`..`, absolute paths, symlinks) before the
        # write - schema validation alone does not check this.
        target = (ROOT / args["path"]).resolve()
        if not target.is_relative_to(ROOT):
            tool_results.append({"type": "tool_result", "tool_use_id": block.id, "is_error": True,
                                 "content": "path escapes the project root"})
            continue
        tool_results.append({"type": "tool_result", "tool_use_id": block.id,
                             "content": run_tool(block.name, {**args, "path": str(target)})})
    messages.append({"role": "assistant", "content": response.content})
    messages.append({"role": "user", "content": tool_results})
```

---

## Getting the Final Message

```python
with client.messages.stream(
    model="claude-opus-5-6",
    max_tokens=64000,
    messages=[{"role": "user", "content": "Hello"}]
) as stream:
    for text in stream.text_stream:
        print(text, end="", flush=True)

    # Get full message after streaming
    final_message = stream.get_final_message()
    print(f"\n\nTokens used: {final_message.usage.output_tokens}")
```

The SDK assembles the text, tool inputs and usage, so don't collect them from events yourself.

---

## Error Handling in Streams

```python
try:
    with client.messages.stream(
        model="claude-opus-5-6",
        max_tokens=64000,
        messages=[{"role": "user", "content": "Write a story"}]
    ) as stream:
        for text in stream.text_stream:
            print(text, end="", flush=True)
except anthropic.APIConnectionError:
    print("\nConnection lost. Please retry.")
except anthropic.RateLimitError:
    print("\nRate limited. Please wait and retry.")
except anthropic.APIStatusError as e:
    print(f"\nAPI error: {e.status_code}")
```

---

## Stream Event Types

| Event Type            | Description                 | When it fires                     |
| --------------------- | --------------------------- | --------------------------------- |
| `message_start`       | Contains message metadata   | Once at the beginning             |
| `content_block_start` | New content block beginning | When a text/tool_use block starts |
| `content_block_delta` | Incremental content update  | For each token/chunk              |
| `content_block_stop`  | Content block complete      | When a block finishes             |
| `message_delta`       | Message-level updates       | Contains `stop_reason`, usage     |
| `message_stop`        | Message complete            | Once at the end                   |

## Best Practices

1. **Always flush output** - Use `flush=True` to show tokens immediately
2. **Handle partial responses** - If the stream is interrupted, you may have incomplete content
3. **Track token usage** - The `message_delta` event contains usage information
4. **Use timeouts** - Set appropriate timeouts for your application
5. **Default to streaming** - Use `.get_final_message()` to get the complete response even when streaming, giving you timeout protection without needing to handle individual events
6. **Large `max_tokens` without streaming raises `ValueError`** - The SDK refuses non-streaming requests it estimates will exceed ~10 minutes (idle connections drop). Pass `stream=True` / use `messages.stream()`, or explicitly override `timeout`, to suppress the guard.
