# Managed Agents - Python

> **Bindings not shown here:** This README covers the most common managed-agents flows for Python. If you need a class, method, namespace, field, or behavior that isn't shown, fetch the Python SDK repo **or the relevant docs page** from `shared/live-sources.md` rather than guess. Do not extrapolate from cURL shapes or another language's SDK.

> **Agents are persistent - create once, reference by ID.** Store the agent ID returned by `agents.create` and pass it to every subsequent `sessions.create`; do not call `agents.create` in the request path. **Recommended:** define agents and environments as version-controlled files synced with `ant apply` - see `shared/anthropic-cli.md` (its live-docs URL is in `shared/live-sources.md`). The CLI owns the control plane (create/update); your code owns the data plane (sessions with the stored ID). The examples below show in-code creation for when you must provision programmatically; in production the create call belongs in setup, not in the request path.

## Installation

```bash
pip install anthropic
```

## Client Initialization

```python
import anthropic

# Default - resolves credentials from the environment:
# ANTHROPIC_API_KEY, or ANTHROPIC_AUTH_TOKEN, or an `ant auth login` profile.
# Prefer this for local dev; don't hardcode a key.
client = anthropic.Anthropic()

# Explicit API key (only when you must inject a specific key)
client = anthropic.Anthropic(api_key="your-api-key")
```

---

## Create an Environment

```python
environment = client.beta.environments.create(
    name="my-dev-env",
    config={
        "type": "cloud",
        "networking": {"type": "limited", "allow_package_managers": True, "allow_mcp_servers": True},
    },
)
print(environment.id)  # env_...
```

---

## Create an Agent (required first step)

> Warning: **A session needs an agent that already exists.** `model`/`system`/`tools` are set on the agent object; a session can override them for that session only, with the `agent_with_overrides` form of `agent` (`shared/managed-agents-core.md` § Override agent configuration for a session). Always start with `agents.create()` - the session takes `agent=agent.id` or `agent={"type": "agent", "id": agent.id, "version": agent.version}`.

### Minimal

The examples on this page turn both web tools off. Set `enabled` to true on `web_fetch` / `web_search` only when the job as described needs the web (a general-purpose or open-ended job stays off; tell the user how to switch it on) - see `shared/managed-agents-tools.md` § Agent Toolset. They also set the `auto` permission policy, under which a call can pause for your approval - the event loop under Stream Events answers it. When nobody is watching the run, answer `deny`; never answer `allow` to every paused call.

```python
# 1. Create the agent (reusable, versioned)
agent = client.beta.agents.create(
    name="Coding Assistant",
    model="claude-opus-5-6",
    tools=[
        {
            "type": "agent_toolset_20260401",
            "default_config": {"enabled": True, "permission_policy": {"type": "auto"}},
            "configs": [
                {"name": "web_fetch", "enabled": False},
                {"name": "web_search", "enabled": False},
            ],
        },
    ],
)

# 2. Start a session
session = client.beta.sessions.create(
    agent={"type": "agent", "id": agent.id, "version": agent.version},
    environment_id=environment.id,
    async_tools={"type": "enabled"},
)
print(session.id, session.status)
print(f"Trace: https://platform.claude.com/workspaces/default/agents/sessions/{session.id}")  # swap 'default' for your workspace ID if the API key is not in the Default workspace
```

### With system prompt and custom tools

```python
import os

agent = client.beta.agents.create(
    name="Code Reviewer",
    model="claude-opus-5-6",
    system="You are a senior code reviewer.",
    tools=[
        {
            "type": "agent_toolset_20260401",
            "default_config": {"permission_policy": {"type": "auto"}},
            "configs": [
                {"name": "web_fetch", "enabled": False},
                {"name": "web_search", "enabled": False},
            ],
        },
        {
            "type": "custom",
            "name": "run_tests",
            "description": "Run the test suite",
            "input_schema": {
                "type": "object",
                "properties": {
                    "test_path": {"type": "string", "description": "Path to test file"}
                },
                "required": ["test_path"],
            },
            "permission_policy": {"type": "auto"},
        },
    ],
)

session = client.beta.sessions.create(
    agent={"type": "agent", "id": agent.id, "version": agent.version},
    environment_id=environment.id,
    async_tools={"type": "enabled"},
    title="Code review session",
    resources=[
        {
            "type": "github_repository",
            "url": "https://github.com/owner/repo",
            "mount_path": "/workspace/repo",
            "authorization_token": os.environ["GITHUB_TOKEN"],
            "checkout": {"type": "branch", "name": "main"},
        }
    ],
)
```

---

## Send a User Message

```python
client.beta.sessions.events.send(
    session_id=session.id,
    events=[
        {
            "type": "user.message",
            "content": [{"type": "text", "text": "Review the auth module"}],
        }
    ],
)
```

> Tip: **Stream-first:** Open the stream *before* sending the message. The stream only delivers events that occur after it opens. See [Steering Patterns](../../shared/managed-agents-events.md#steering-patterns).

---

## Define an Outcome (default kickoff for one deliverable)

When the session's job is one checkable deliverable - an artifact, a report, a PR - kick off with `user.define_outcome` instead of `user.message`: the harness grades each iteration against your rubric and the agent revises until it passes. Send one or the other, never both. See [Outcomes](../../shared/managed-agents-outcomes.md) for the event reference and rubric-writing guidance. The job below reads live prices, so its agent needs `web_search` and `web_fetch` set to `enabled: true`. Under the `limited` networking created above, those tools reach only the hosts in `allowed_hosts`, and with none listed they return no page or search result: list the sites the job reads there (a listed host is also open to the sandbox). When the sites can't be listed in advance, the other mode is `unrestricted`, which gives the whole sandbox full egress, not only the web tools: offer it to the user with that warning, do not choose it for them, and if they take it, keep secrets and sensitive files out of the sandbox (see [Environments](../../shared/managed-agents-environments.md)).

```python
STARTER_RUBRIC = """# Report rubric - starter, tune the criteria
- Output is a single `report.md` in /mnt/session/outputs/
- Every claim cites a source URL
- Includes a summary table with one row per competitor
- Prices are current as of the run date and each row says where it was read from
- No placeholder text, TODOs, or empty sections remain
"""

client.beta.sessions.events.send(
    session_id=session.id,
    events=[
        {
            "type": "user.define_outcome",
            "description": "Write a competitor-pricing report as report.md",
            "rubric": {"type": "text", "content": STARTER_RUBRIC},
            "max_iterations": 5,  # optional; default 3, max 20
        }
    ],
)
```

---

## Stream Events (SSE)

A stream can fail, or end with no error before the turn is over, so reconnect until you read the status that ends the turn (`shared/managed-agents-client-patterns.md` Pattern 1).

```python
import json

# Stream-first: open stream, then send while stream is live
with client.beta.sessions.events.stream(
    session_id=session.id,
) as stream:
    client.beta.sessions.events.send(
        session_id=session.id,
        events=[{"type": "user.message", "content": [{"type": "text", "text": "..."}]}],
    )
    for event in stream:
        ...  # process events

# Standalone stream iteration:
with client.beta.sessions.events.stream(
    session_id=session.id,
) as stream:
    for event in stream:
        if event.type == "agent.message":
            for block in event.content:
                if block.type == "text":
                    print(block.text, end="", flush=True)
        elif event.type == "agent.custom_tool_use":
            # Custom tool invocation
            print(f"\nCustom tool call: {event.name}")
            print(f"Input: {json.dumps(event.input)}")
            # evaluated_permission decides whether you run it (full loop below)
        elif (event.type == "agent.tool_use" or event.type == "agent.mcp_tool_use") and event.evaluated_permission == "ask":
            # Paused for your decision (always_ask, or auto with no determination)
            client.beta.sessions.events.send(
                session_id=session.id,
                events=[{
                    "type": "user.tool_confirmation",
                    "tool_use_id": event.id,
                    # you write approve(): ask a person or apply your own rule; deny when unattended
                    "result": "allow" if approve(event) else "deny",
                }],
            )
        elif event.type == "session.status_idle":
            print("\n--- Agent idle ---")
            if event.stop_reason.type != "requires_action":  # requires_action: waiting on you, keep streaming
                break
        elif event.type == "session.status_terminated":
            print("\n--- Session terminated ---")
            break
```

---

## Run Custom Tools with the Session Tool Runner

The SDK runs allowed custom tool calls for you, sends their results and reconnects. It doesn't send confirmations or show you the agent's messages, so run it beside your event loop. Here that is `follow_session`, which you write from Stream Events above with the async client. It sends the `user.message` and must reconnect until the turn is over (`shared/managed-agents-client-patterns.md` Pattern 1), because the runner stops when it returns. **Extend its `ask` branch to `agent.custom_tool_use`**, and leave running the tool to the runner. Don't block in `approve()` or an async tool: use `asyncio.to_thread`.

Use the latest SDK: an older runner can run a denied call. For its limits, and when to write the loop yourself, see `shared/managed-agents-tools.md` -> Custom Tools.

```python
import asyncio  # TaskGroup needs Python 3.11+

from anthropic import AsyncAnthropic, beta_async_tool

@beta_async_tool
async def run_tests(test_path: str) -> str:  # named as on the agent
    return "All 42 tests passed."

async def main() -> None:
    client = AsyncAnthropic()
    runner = client.beta.sessions.events.tool_runner(session.id, tools=[run_tests], max_idle=None)
    async with asyncio.TaskGroup() as group:
        running = group.create_task(runner.until_done())
        await follow_session(client)
        running.cancel()

asyncio.run(main())
```

---

## Provide Custom Tool Result

```python
client.beta.sessions.events.send(
    session_id=session.id,
    events=[
        {
            "type": "user.custom_tool_result",
            "custom_tool_use_id": "sevt_abc123",
            "content": [{"type": "text", "text": "All 42 tests passed."}],
        }
    ],
)
```

---

## Poll Events

```python
events = client.beta.sessions.events.list(
    session_id=session.id,
)
for event in events.data:
    print(f"{event.type}: {event.id}")
```

> Warning: **Prefer the SDK over raw `requests`/`httpx`.** If you hand-roll a poll loop, don't assume `timeout=(5, 60)` or `httpx.Timeout(120)` caps total call duration - both are **per-chunk** read timeouts (reset on every byte), so a trickling response can block forever. For a hard wall-clock deadline, track `time.monotonic()` at the loop level and bail explicitly, or wrap with `asyncio.wait_for()`. See [Receiving Events](../../shared/managed-agents-events.md#receiving-events).

---

## Full Streaming Loop with Custom Tools

This example handles each custom tool call by its `evaluated_permission`. You write `call_tool(name, input)` and `approved_by_user(name, input)`. Open the stream before you send the `user.message`.

```python
with client.beta.sessions.events.stream(session.id) as stream:
    for event in stream:
        match event.type:
            case "agent.custom_tool_use":
                match event.evaluated_permission:
                    case "allow":
                        client.beta.sessions.events.send(
                            session.id,
                            events=[
                                {
                                    "type": "user.custom_tool_result",
                                    "custom_tool_use_id": event.id,
                                    "content": [
                                        {
                                            "type": "text",
                                            "text": call_tool(event.name, event.input),
                                        }
                                    ],
                                },
                            ],
                        )
                    case "ask":
                        approved = approved_by_user(event.name, event.input)
                        client.beta.sessions.events.send(
                            session.id,
                            events=[
                                {
                                    "type": "user.tool_confirmation",
                                    "tool_use_id": event.id,
                                    "result": "allow" if approved else "deny",
                                },
                            ],
                        )
                        if approved:
                            client.beta.sessions.events.send(
                                session.id,
                                events=[
                                    {
                                        "type": "user.custom_tool_result",
                                        "custom_tool_use_id": event.id,
                                        "content": [
                                            {
                                                "type": "text",
                                                "text": call_tool(
                                                    event.name, event.input
                                                ),
                                            }
                                        ],
                                    },
                                ],
                            )
                # On deny, do nothing: the server answers the call itself.
            case "session.status_idle" if event.stop_reason.type != "requires_action":
                break
```

This example doesn't handle dropped streams or restarts, and it stops on a tool error or a failed send. If an interrupt closes a call before the tool starts, for example while someone is approving it, the tool still runs. The reference loop below handles all of these. For built-in and MCP tools, add the `ask` branch from Stream Events above.

---

## Reference: Custom Tool Loop

Start from this loop for a client that real users depend on, if a call can need approval or take over 325 seconds. It keeps each call's state from the session's own events, so it can reconnect or restart, answers calls side by side, and retries failed sends. It takes the first processed `user.tool_confirmation` for a call as the decision, whoever sent it, so another client or an earlier run of this process can approve, and an allow ends a prompt that is still open. A script that can use an API key, a Claude API access token or a self-hosted worker's cloud credentials can approve its own call this way, so keep those out of its reach (`shared/managed-agents-async-tools.md` -> Scripts can answer calls too). If you can't, record your user's answer before you send it, and run an `ask` call only if that record allows it. A tool that was running when the process died runs again, so make your tools safe to repeat.

Here `call_tool` and `approved_by_user` are `async`. The loop needs Python 3.11 or later, and `anthropic` 2.19.0 or later, the first version with permission policies on custom tools. Send the `user.message` before you start the loop. When it starts, the loop reads the history, and ends at once if the last turn there is over.

```python
import asyncio

from anthropic import APIError, AsyncAnthropic

sessions = AsyncAnthropic(max_retries=10).beta.sessions
seen, calls, states, tasks = set(), {}, {}, {}
done = False


async def send(event) -> None:
    while True:
        try:
            await sessions.events.send(session.id, events=[event])
            return
        except APIError as error:
            status = getattr(error, "status_code", None) or 500
            if status in (401, 403):
                raise
            if status < 500 and status not in (408, 409, 429):
                # A retry can't change this answer. For example, the session was archived.
                print(f"Send refused, so dropping it: {error}")
                return
            print(f"Send failed, retrying in 10 seconds: {error}")
            await asyncio.sleep(10)


async def confirm(call) -> None:
    approved = await approved_by_user(call.name, call.input)
    await send(
        {
            "type": "user.tool_confirmation",
            "tool_use_id": call.id,
            "result": "allow" if approved else "deny",
        }
    )


async def run(call) -> None:
    is_error = False
    try:
        text = await call_tool(call.name, call.input)
    except Exception as error:
        text, is_error = f"Tool failed: {error}", True
    await send(
        {
            "type": "user.custom_tool_result",
            "custom_tool_use_id": call.id,
            "content": [{"type": "text", "text": text or "(no output)"}],
            "is_error": is_error,
        }
    )


def track(event) -> None:
    global done
    if event.id in seen:
        return
    if event.processed_at:
        seen.add(event.id)
    elif event.type == "user.tool_confirmation":
        # This confirmation is only queued, and the server can still drop it.
        return
    match event.type:
        case "agent.custom_tool_use" | "agent.tool_use" | "agent.mcp_tool_use":
            calls[event.id] = event
        case "user.tool_confirmation":
            states.setdefault(event.tool_use_id, event.result)
        case "user.custom_tool_result":
            states[event.custom_tool_use_id] = "closed"
        case "agent.tool_result":
            states[event.tool_use_id] = "closed"
        case "agent.mcp_tool_result":
            states[event.mcp_tool_use_id] = "closed"
        case "session.thread_status_idle":
            if event.stop_reason.type != "requires_action":
                drop_thread(event.session_thread_id)
        case "session.thread_status_terminated":
            drop_thread(event.session_thread_id)
        case "session.status_idle":
            done = event.stop_reason.type != "requires_action"
            if done:
                calls.clear()
        case "session.status_running" | "user.message" | "user.define_outcome":
            done = False
        case "session.status_terminated" | "session.deleted":
            calls.clear()


# When the server closes a subagent's call, this stream can show only the thread's status.
def drop_thread(thread_id: str) -> None:
    for call in list(calls.values()):
        if call.session_thread_id == thread_id:
            del calls[call.id]


def next_step(call):
    state = states.get(call.id, call.evaluated_permission)
    if state == "ask":
        return confirm
    if call.type != "agent.custom_tool_use" or state in ("deny", "closed"):
        return None
    if state == "allow":
        return run
    raise RuntimeError(f"Not running {call.id}: its permission is {state}")


def update_tasks(group) -> None:
    steps = {(next_step(call), call.id): call for call in calls.values()}
    for key in tasks.keys() - steps.keys():
        tasks.pop(key).cancel()
    for (step, call_id), call in steps.items():
        if step and (step, call_id) not in tasks:
            tasks[step, call_id] = group.create_task(step(call))


async def main() -> None:
    global done
    async with asyncio.TaskGroup() as group:
        while True:
            try:
                # Open the stream before listing history, so no event falls between them.
                async with await sessions.events.stream(session.id) as stream:
                    if (await sessions.retrieve(session.id)).status == "terminated":
                        break
                    # Rebuild from the whole history, so nothing depends on what an earlier stream delivered.
                    seen.clear()
                    calls.clear()
                    states.clear()
                    done = False
                    async for event in sessions.events.list(session.id):
                        track(event)
                    update_tasks(group)
                    if done:
                        break
                    async for event in stream:
                        track(event)
                        update_tasks(group)
                        if done:
                            break
            except APIError as error:
                status = getattr(error, "status_code", None) or 500
                # An error event inside the stream has status 200, and reconnects.
                if 400 <= status < 500 and status not in (408, 409, 429):
                    raise
                print(f"Stream failed, reconnecting: {error}")
            await asyncio.sleep(1)
        for task in tasks.values():
            task.cancel()


asyncio.run(main())
```

---

## Upload a File

```python
with open("data.csv", "rb") as f:
    file = client.beta.files.upload(
        file=f,
    )

# Use in a session
session = client.beta.sessions.create(
    agent={"type": "agent", "id": agent.id, "version": agent.version},
    environment_id=environment.id,
    async_tools={"type": "enabled"},
    resources=[{"type": "file", "file_id": file.id, "mount_path": "/data.csv"}],
)
```

---

## List and Download Session Files

List files the agent wrote to `/mnt/session/outputs/` during a session, then download them.

```python
import os

out_dir = os.path.join("session_files", session.id)
os.makedirs(out_dir, exist_ok=True)

# List files associated with a session
files = client.beta.files.list(
    scope_id=session.id,
    betas=["managed-agents-2026-04-01"],
)
for f in files.data:
    if not f.downloadable:
        continue  # the list also holds the files you mounted
    file_content = client.beta.files.download(f.id)
    # f.filename is untrusted, so don't use it as a path
    out_path = os.path.join(out_dir, f.id)
    file_content.write_to_file(out_path)
    print(f"Saved {f.filename} to {out_path}")
```

> Tip: There's a brief indexing lag (~1-3s) between `session.status_idle` and output files appearing in `files.list`. Retry once or twice if the list is empty.

---

## Session Management

```python
# Get session details
session = client.beta.sessions.retrieve(session_id="sesn_011CZxAbc123Def456")
print(session.status, session.usage)

# List sessions
sessions = client.beta.sessions.list()

# Delete a session
client.beta.sessions.delete(session_id="sesn_011CZxAbc123Def456")

# Archive a session
client.beta.sessions.archive(session_id="sesn_011CZxAbc123Def456")
```

---

## MCP Server Integration

```python
# Agent declares MCP server (no auth here - auth goes in a vault)
agent = client.beta.agents.create(
    name="MCP Agent",
    model="claude-opus-5-6",
    mcp_servers=[
        {"type": "url", "name": "my-tools", "url": "https://my-mcp-server.example.com/sse"},
    ],
    tools=[
        {
            "type": "agent_toolset_20260401",
            "default_config": {"enabled": True, "permission_policy": {"type": "auto"}},
            "configs": [
                {"name": "web_fetch", "enabled": False},
                {"name": "web_search", "enabled": False},
            ],
        },
        {"type": "mcp_toolset", "mcp_server_name": "my-tools"},
    ],
)

# Session attaches vault(s) containing credentials for those MCP server URLs
session = client.beta.sessions.create(
    agent=agent.id,
    environment_id=environment.id,
    async_tools={"type": "enabled"},
    vault_ids=[vault.id],
)
```

See `shared/managed-agents-tools.md` §Vaults for creating vaults and adding credentials.
