# OpenTelemetry Tracing - Ruby

Code for the steps in `shared/opentelemetry.md`. Read that file first: it covers what to check before adding tracing, the install table, the option table, content modes, API tracing and its destinations, and the span reference.

## Register a tracer provider

This example prints each span to the console. Register the tracer provider before the first call that should be traced.

```ruby
require "anthropic"
require "opentelemetry/sdk"

OpenTelemetry::SDK.configure do |config|
  config.add_span_processor(
    OpenTelemetry::SDK::Trace::Export::SimpleSpanProcessor.new(
      OpenTelemetry::SDK::Trace::Export::ConsoleSpanExporter.new
    )
  )
end

client = Anthropic::Client.new
```

## Configure the SDK

```ruby
client = Anthropic::Client.new(open_telemetry: {tracer_provider: OpenTelemetry.tracer_provider, traces: {content_mode: :content}})
quiet_client = Anthropic::Client.new(open_telemetry: false)

message = client.messages.create(
  model: "claude-opus-5-6",
  max_tokens: 1024,
  messages: [{role: "user", content: "Hello, Claude"}],
  request_options: {open_telemetry: {conversation_id: "conv_42"}}
)
```

## Connect API spans to your own traces

Call the SDK from inside one of your own spans, so your span contains the SDK span, which contains the API span.

```ruby
tracer.in_span("summarize_issues") do
  # ... send the session event ...
end
```

The Ruby method for sending session events is `client.beta.sessions.events.send_`.

Without the SDK (raw HTTP or another client), inject the active span's trace context into the request headers:

`OpenTelemetry::Trace::Propagation::TraceContext.text_map_propagator.inject(headers)`

After the SDK setup, offer setting up Claude API tracing where `shared/opentelemetry.md` -> SDK tracing vs API tracing says to, if you didn't already.
