# Streaming - Ruby

## Streaming

```ruby
stream = client.messages.stream(
  model: :"claude-opus-5-6",
  max_tokens: 64000,
  messages: [{ role: "user", content: "Write a haiku" }]
)

stream.text.each { |text| print(text) }

message = stream.accumulated_message  # waits for the end of the stream
puts message.usage.output_tokens      # final usage
```

`client.messages.stream` is the way to stream: `client.messages.create(..., stream: true)` raises `ArgumentError`. With beta features, call `client.beta.messages.stream(..., betas: [...])`, which has the same helpers. Call `stream.text` before `stream.accumulated_message`: once the stream is consumed, `stream.text` yields nothing.

### Tool input

On a new stream created with `tools:`, `stream.each` yields the raw events plus helper events. Tool input arrives as fragments, and the accumulated message holds it parsed:

```ruby
stream.each do |event|
  print(event.partial_json) if event.is_a?(Anthropic::Streaming::InputJsonEvent)
end

stream.accumulated_message.content.each do |block|
  puts block.input if block.type == :tool_use
end
```

---

