# Managed Agents - Ruby

> **Bindings not shown here:** This README covers the most common managed-agents flows for Ruby. If you need a class, method, namespace, field, or behavior that isn't shown, fetch the Ruby SDK repo **or the relevant docs page** from `shared/live-sources.md` rather than guess. Do not extrapolate from cURL shapes or another language's SDK.

> **Agents are persistent - create once, reference by ID.** Store the agent ID returned by `client.beta.agents.create` and pass it to every subsequent `client.beta.sessions.create`; do not call `agents.create` in the request path. **Recommended:** define agents and environments as version-controlled files synced with `ant apply` - see `shared/anthropic-cli.md` (its live-docs URL is in `shared/live-sources.md`). The CLI owns the control plane (create/update); your code owns the data plane (sessions with the stored ID). The examples below show in-code creation for when you must provision programmatically; in production the create call belongs in setup, not in the request path.

## Installation

```bash
gem install anthropic
```

## Client Initialization

> **Sign-in, through at least gem 2.22.0:** the client never renews an `ant auth login` sign-in. See `ruby/claude-api/README.md`.

```ruby
require "anthropic"

# Default - resolves credentials from the environment:
# ANTHROPIC_API_KEY, or ANTHROPIC_AUTH_TOKEN, or an `ant auth login` profile.
# Prefer this for local dev; don't hardcode a key.
client = Anthropic::Client.new

# Explicit API key (only when you must inject a specific key)
client = Anthropic::Client.new(api_key: "your-api-key")
```

> Warning: **Trailing underscores:** The Ruby SDK uses `system_:` and `send_(` (trailing underscore) to avoid shadowing `Kernel#system` and `Kernel#send`. Use these forms throughout managed-agents code.

---

## Create an Environment

```ruby
environment = client.beta.environments.create(
  name: "my-dev-env",
  config: {
    type: "cloud",
    networking: {type: "limited", allow_package_managers: true, allow_mcp_servers: true}
  }
)
puts "Environment ID: #{environment.id}" # env_...
```

---

## Create an Agent (required first step)

> Warning: **A session needs an agent that already exists.** `model`/`system_`/`tools` are set on the agent object; a session can override them for that session only, with the `agent_with_overrides` form of `agent` (`shared/managed-agents-core.md` § Override agent configuration for a session). Always start with `client.beta.agents.create()` - the session takes `agent: agent.id` or the typed hash form `agent: {type: "agent", id: agent.id, version: agent.version}`.

### Minimal

The examples on this page turn both web tools off. Set `enabled` to true on `web_fetch` / `web_search` only when the job as described needs the web (a general-purpose or open-ended job stays off; tell the user how to switch it on) - see `shared/managed-agents-tools.md` § Agent Toolset. They also set the `auto` permission policy, under which a call can pause for your approval - the event loop under Stream Events answers it. When nobody is watching the run, answer `deny`; never answer `allow` to every paused call.

```ruby
# 1. Create the agent (reusable, versioned)
agent = client.beta.agents.create(
  name: "Coding Assistant",
  model: :"claude-opus-5-6",
  system_: "You are a helpful coding assistant.",
  tools: [
    {
      type: "agent_toolset_20260401",
      default_config: {permission_policy: {type: "auto"}},
      configs: [
        {name: "web_fetch", enabled: false},
        {name: "web_search", enabled: false}
      ]
    }
  ]
)

# 2. Start a session
session = client.beta.sessions.create(
  agent: {type: "agent", id: agent.id, version: agent.version},
  environment_id: environment.id,
  async_tools: {type: "enabled"},
  title: "Quickstart session"
)
puts "Session ID: #{session.id}"
puts "Trace: https://platform.claude.com/workspaces/default/agents/sessions/#{session.id}"  # swap 'default' for your workspace ID if the API key is not in the Default workspace
```

### Updating an Agent

An update that changes the agent creates a new version; the agent object is immutable per version.

```ruby
updated_agent = client.beta.agents.update(
  agent.id,
  version: agent.version,
  system_: "You are a helpful coding agent. Always write tests."
)
puts "New version: #{updated_agent.version}"

# List all versions
client.beta.agents.versions.list(agent.id).auto_paging_each do |version|
  puts "Version #{version.version}: #{version.updated_at.iso8601}"
end

# Archive the agent
archived = client.beta.agents.archive(agent.id)
puts "Archived at: #{archived.archived_at.iso8601}"
```

---

## Send a User Message

```ruby
client.beta.sessions.events.send_(
  session.id,
  events: [{
    type: "user.message",
    content: [{type: "text", text: "Review the auth module"}]
  }]
)
```

> Tip: **Stream-first:** Open the stream *before* sending the message. The stream only delivers events that occur after it opens. See [Steering Patterns](../../shared/managed-agents-events.md#steering-patterns).

---

## Stream Events (SSE)

```ruby
# Open the stream first, then send the user message
stream = client.beta.sessions.events.stream_events(session.id)

client.beta.sessions.events.send_(
  session.id,
  events: [{
    type: "user.message",
    content: [{type: "text", text: "Summarize the repo README"}]
  }]
)

stream.each do |event|
  case event.type
  in :"agent.message"
    event.content.each { |block| print block.text }
  in :"agent.tool_use" | :"agent.mcp_tool_use"
    puts "\n[Using tool: #{event.name}]"
    if event.evaluated_permission == :ask
      # Paused for your decision (always_ask, or auto with no determination)
      client.beta.sessions.events.send_(
        session.id,
        events: [{
          type: "user.tool_confirmation",
          tool_use_id: event.id,
          # you write approve: ask a person or apply your own rule; deny when unattended
          result: approve(event) ? "allow" : "deny"
        }]
      )
    end
  in :"session.status_idle"
    break unless event.stop_reason.type == :requires_action # waiting on you, keep streaming
  in :"session.error"
    puts "\n[Error: #{event.error&.message || "unknown"}]" # work can stay open, so keep streaming
  in :"session.status_terminated"
    break
  else
    # ignore other event types
  end
end
```

> Note: Event `.type` is a Symbol (compare with `:"agent.message"`, not `"agent.message"`).

### Reconnecting and Tailing

When reconnecting mid-session, list past events first to dedupe, then tail live events. Answer paused calls as in the loop above, including an `ask` in the history that has no confirmation and no result.

```ruby
require "set"

stream = client.beta.sessions.events.stream_events(session.id)

# Stream is open and buffering. List history before tailing live.
seen_event_ids = Set.new
client.beta.sessions.events.list(session.id).auto_paging_each { |past| seen_event_ids << past.id }

# Tail live events, skipping anything already seen
stream.each do |event|
  next if seen_event_ids.include?(event.id)
  seen_event_ids << event.id
  case event.type
  in :"agent.message"
    event.content.each { |block| print block.text }
  in :"session.status_idle"
    # requires_action: keep streaming; answer each call at its own event, as under Stream Events
    break unless event.stop_reason.type == :requires_action
  else
    # ignore other event types
  end
end
```

---

## Provide Custom Tool Result

Check the event's `evaluated_permission` first: confirm an `ask` before running the tool, and never run or answer a `deny` (`shared/managed-agents-tools.md` -> Custom Tools).

```ruby
client.beta.sessions.events.send_(
  session.id,
  events: [{
    type: "user.custom_tool_result",
    custom_tool_use_id: "sevt_abc123", # the agent.custom_tool_use event's id
    content: [{type: "text", text: "All 42 tests passed."}]
  }]
)
```

---

## Poll Events

```ruby
client.beta.sessions.events.list(session.id).auto_paging_each do |event|
  puts "#{event.type}: #{event.id}"
end
```

---

## Upload a File

```ruby
require "pathname"

file = client.beta.files.upload(file: Pathname("data.csv"))
puts "File ID: #{file.id}"

# Mount in a session
session = client.beta.sessions.create(
  agent: agent.id,
  environment_id: environment.id,
  async_tools: {type: "enabled"},
  resources: [
    {
      type: "file",
      file_id: file.id,
      mount_path: "/data.csv"
    }
  ]
)
```

### Add and Manage Resources on an Existing Session

```ruby
# Attach an additional file to an open session
resource = client.beta.sessions.resources.add(
  session.id,
  type: "file",
  file_id: file.id
)
puts resource.id # "sesrsc_01ABC..."

# List resources on the session (a memory store entry has no id)
listed = client.beta.sessions.resources.list(session.id)
listed.data.each { |entry| puts "#{entry.id} #{entry.type}" unless entry.type == :memory_store }

# Detach a resource
client.beta.sessions.resources.delete(resource.id, session_id: session.id)
```

---

## List and Download Session Files

```ruby
files = client.beta.files.list(scope_id: "sesn_abc123", betas: ["managed-agents-2026-04-01"])
content = client.beta.files.download(files.data[0].id)
File.binwrite("output.txt", content.read)
```

---

## Session Management

```ruby
# List environments
environments = client.beta.environments.list

# Retrieve a specific environment
env = client.beta.environments.retrieve(environment.id)

# Archive an environment (read-only, existing sessions continue)
client.beta.environments.archive(environment.id)

# Delete an environment (only if no sessions reference it)
client.beta.environments.delete(environment.id)

# Delete a session
client.beta.sessions.delete(session.id)
```

---

## MCP Server Integration

```ruby
# Agent declares MCP server (no auth here - auth goes in a vault)
agent = client.beta.agents.create(
  name: "GitHub Assistant",
  model: :"claude-opus-5-6",
  mcp_servers: [
    {
      type: "url",
      name: "github",
      url: "https://api.githubcopilot.com/mcp/"
    }
  ],
  tools: [
    {
      type: "agent_toolset_20260401",
      default_config: {permission_policy: {type: "auto"}},
      configs: [
        {name: "web_fetch", enabled: false},
        {name: "web_search", enabled: false}
      ]
    },
    {type: "mcp_toolset", mcp_server_name: "github"}
  ]
)

# Session attaches vault(s) containing credentials for those MCP server URLs
session = client.beta.sessions.create(
  agent: {type: "agent", id: agent.id, version: agent.version},
  environment_id: environment.id,
  async_tools: {type: "enabled"},
  vault_ids: [vault.id]
)
```

See `shared/managed-agents-tools.md` §Vaults for creating vaults and adding credentials.

---

## Vaults

```ruby
# Create a vault
vault = client.beta.vaults.create(
  display_name: "Alice",
  metadata: {external_user_id: "usr_abc123"}
)
puts vault.id # "vlt_01ABC..."

# Add an OAuth credential
credential = client.beta.vaults.credentials.create(
  vault.id,
  display_name: "Alice's Slack",
  auth: {
    type: "mcp_oauth",
    mcp_server_url: "https://mcp.slack.com/mcp",
    access_token: "xoxp-...",
    expires_at: "2026-04-15T00:00:00Z",
    refresh: {
      token_endpoint: "https://slack.com/api/oauth.v2.access",
      client_id: "1234567890.0987654321",
      scope: "channels:read chat:write",
      refresh_token: "xoxe-1-...",
      token_endpoint_auth: {
        type: "client_secret_post",
        client_secret: "abc123..."
      }
    }
  }
)

# Rotate the credential (e.g., after a token refresh)
client.beta.vaults.credentials.update(
  credential.id,
  vault_id: vault.id,
  auth: {
    type: "mcp_oauth",
    access_token: "xoxp-new-...",
    expires_at: "2026-05-15T00:00:00Z",
    refresh: {refresh_token: "xoxe-1-new-..."}
  }
)

# Archive a vault
client.beta.vaults.archive(vault.id)
```

---

## GitHub Repository Integration

Mount a GitHub repository as a session resource (a vault holds the GitHub MCP credential):

```ruby
session = client.beta.sessions.create(
  agent: agent.id,
  environment_id: environment.id,
  async_tools: {type: "enabled"},
  vault_ids: [vault.id],
  resources: [
    {
      type: "github_repository",
      url: "https://github.com/org/repo",
      mount_path: "/workspace/repo",
      authorization_token: "ghp_your_github_token"
    }
  ]
)
```

Multiple repositories on the same session:

```ruby
resources = [
  {
    type: "github_repository",
    url: "https://github.com/org/frontend",
    mount_path: "/workspace/frontend",
    authorization_token: "ghp_your_github_token"
  },
  {
    type: "github_repository",
    url: "https://github.com/org/backend",
    mount_path: "/workspace/backend",
    authorization_token: "ghp_your_github_token"
  }
]
```

Rotating a repository's authorization token:

```ruby
listed = client.beta.sessions.resources.list(session.id)
repo_resource_id = listed.data.first.id

client.beta.sessions.resources.update(
  repo_resource_id,
  session_id: session.id,
  authorization_token: "ghp_your_new_github_token"
)
```
