# Admin API (Organization Management)

Read this file when the user wants to manage their Anthropic organization programmatically: members and roles, invites, workspaces and workspace members, API keys, rate limit reports, usage and cost reports, service accounts, workload identity federation (WIF), or customer-managed encryption keys (CMEK). It also covers user profiles for end customers, which are a separate API (see User Profiles).

The Admin API lives under `https://api.anthropic.com/v1/organizations/*`. It manages the organization itself - it does not send messages. It is available in every SDK (releases from **August 26, 2026** on) under `client.beta.organization`, and in the `ant` CLI under `ant beta:organization`. Current SDK releases also have endpoints for Claude Enterprise organizations: the Claude Enterprise Analytics API (`.analytics`), RBAC groups and roles (`.rbac_groups`, `.rbac_roles`) and spend limits (`.spend_limits`). Claude Enterprise organizations call them with a scoped key that the primary owner creates in claude.ai with the matching scopes (custom-role reads use `read:members`), not an `sk-ant-admin` key. An early-access preview lets some Console organizations use their admin credential here instead, to set, read, list and delete spend limits on their organization and workspaces. The Usage and Cost Analytics API (`.analytics.usage`, `.analytics.cost`), which is separate from the Claude Enterprise Analytics API though it shares the `.analytics` accessor, serves Console and Claude Enterprise organizations alike: see Usage and Cost Analytics below. The Admin API's older usage and cost reports (`GET /v1/organizations/usage_report/messages`, `GET /v1/organizations/cost_report`) are legacy but still supported, and are **not** in the SDKs - call those with raw HTTP.

## Authentication

Two kinds of credential, both read automatically by the default SDK client and the CLI:

| Credential | Env var | HTTP header | Covers |
| --- | --- | --- | --- |
| Admin API key (`sk-ant-admin...`), or an organization-scoped API key linked to a user or service account | `ANTHROPIC_API_KEY` | `x-api-key` or `authorization: Bearer` | Most endpoints |
| `org:admin` OAuth token | `ANTHROPIC_AUTH_TOKEN` | `authorization: Bearer` | Nearly all Admin API endpoints of a Console organization, including the OAuth-only ones (for organization webhooks, see below). Not the Compliance API's Activity Feed, which takes an Admin API key |

- **API key header:** the API accepts an API key in either header; the SDK and CLI releases that send API version `2026-10-21` send it as `authorization: Bearer`.
- **OAuth-only endpoints:** service accounts, federation issuers, and federation rules reject API keys - they require an `org:admin` OAuth token. So do requests that create, change or delete a telemetry destination (`shared/opentelemetry.md`).
- **Precedence gotcha:** when both env vars are set, the SDK and the CLI use the API key. When using a bearer token, leave `ANTHROPIC_API_KEY` unset in that shell.
- Admin API keys are created in the Claude Console by organization admins.
- Workspace-scoped API keys do not work on these endpoints (except `GET /v1/organizations/me`), and an Admin API key, or a token with only the `org:admin` scope, doesn't work on the Messages API.
- On these endpoints, an `org:admin` token isn't confined to the workspace it's bound to, but one bound to a workspace other than the Default Workspace can't use the organization webhooks endpoints (`/v1/organizations/webhooks`). Use an Admin API key, or a token bound to the Default Workspace or to no workspace (for no workspace, log in under a new profile with `--scope "org:admin"` and no other scope, plus `--base-url https://api.anthropic.com` as below).

**Interactive OAuth token** - log in with the `ant` CLI under a dedicated profile (keeps routine commands from running with elevated access), then export the token. Tokens are short-lived; on 401, re-run the export. Profile and scope mechanics (`--admin` versus `--scope`, switching profiles): `shared/anthropic-cli.md`.

```bash
ant profile list   # note the active profile, marked *
ant auth login --profile admin --scope "org:admin" --base-url https://api.anthropic.com
ant profile set base_url https://api.anthropic.com --profile admin   # an existing profile keeps the base URL of its first login
unset ANTHROPIC_BASE_URL   # otherwise a proxy or gateway named there gets the admin token
export ANTHROPIC_AUTH_TOKEN=$(ant auth print-credentials --profile admin --access-token)
# When done: unset ANTHROPIC_AUTH_TOKEN, then ant profile activate <the profile marked before the login, or another if none or admin was marked>; with no other profile, env -u ANTHROPIC_BASE_URL ant auth logout --all (removes every profile and credential)
# Then set ANTHROPIC_BASE_URL again if it was set, or close this shell: until then its calls skip that proxy or gateway
```

**Automated workloads (CI)** - don't log in interactively. Create a federation rule with `oauth_scope: org:admin` targeting a service account whose `organization_role` is `admin` (this one rule must be created by a human in the Claude Console), then point the client at it with the federation env vars and construct it with no arguments - the SDK/CLI performs the token exchange automatically and refreshes before expiry:

```bash
export ANTHROPIC_FEDERATION_RULE_ID=fdrl_...       # the org:admin rule
export ANTHROPIC_ORGANIZATION_ID=<org-uuid>
export ANTHROPIC_SERVICE_ACCOUNT_ID=svac_...       # optional: the rule's target service account
export ANTHROPIC_IDENTITY_TOKEN_FILE=/path/to/jwt  # or ANTHROPIC_IDENTITY_TOKEN
```

By default, a JWT with a `jti` claim (GitHub Actions tokens have one) is accepted once, so write a fresh one to the file before each new process and each refresh. For several `ant` commands, use a federation profile instead: it saves the access token between them.

**curl** also needs an `anthropic-version` header on every request (for example `2026-10-21`).

## Fields removed in API version `2026-10-21`

On API version `2026-10-21`, which the SDK and CLI releases under `shared/api-version-migration.md` -> Set the version send by default, the responses below no longer include the old field, and no error says so. Read the new field instead.

| Endpoints | Old field | New field |
| --- | --- | --- |
| RBAC groups: create, list, retrieve, update | `roles` | `role_ids` |
| RBAC group members: list, add, remove | `group_id` | `rbac_group_id` |
| RBAC roles: list, retrieve | `name` | `display_name` |
| Organization and workspace rate limits: list, and setting a workspace's limits | `group_type` | `group.type` |
| API keys: list, retrieve, update | `workspace_id` | `scope` (different values, below) |
| Claude Enterprise Analytics per-user usage and cost reports | `actor.email` | `actor.email_address` |
| Claude Enterprise Analytics activity summaries | `summaries` | `data` |

On `2023-06-01`, an API key's `workspace_id` is `null` both for a key in the Default Workspace and for an all-workspaces key. On `2026-10-21`, `scope.workspace_id` is the real ID of the key's workspace, the Default Workspace included, and an all-workspaces key has `scope: {"type": "organization"}` with no `workspace_id`. The `group_type` query parameter and the API key list's `workspace_id` filter are unchanged. To migrate existing code, follow change 4 in `shared/api-version-migration.md`.

## Endpoint Coverage

SDK accessor shown in Python spelling; see the per-language table below for naming conventions.

| Resource | REST path | SDK accessor (`client.beta.organization` +) | CLI (`ant beta:organization` +) |
| --- | --- | --- | --- |
| Organization info | `GET /v1/organizations/me` | `.retrieve()` | `retrieve` |
| Members | `/v1/organizations/users` | `.users` - `list`, `update`, `remove` | `:users list\|update\|remove` |
| Invites | `/v1/organizations/invites` | `.invites` - `create`, `list`, `delete` | `:invites create\|list\|delete` |
| Workspaces | `/v1/organizations/workspaces` | `.workspaces` - `create`, `retrieve`, `list`, `update`, `archive` | `:workspaces create\|list\|update\|archive` |
| Workspace members | `/v1/organizations/workspaces/{id}/members` | `.workspaces.members` - `add`, `list`, `update`, `remove` | `:workspaces:members add\|list\|update\|remove` |
| API keys | `/v1/organizations/api_keys` | `.api_keys` - `list`, `update` | `:api-keys list\|update` |
| Org rate limits | `GET /v1/organizations/rate_limits` | `.rate_limits.list(model=..., group_type=...)` | `:rate-limits list` |
| Workspace rate limits | `GET /v1/organizations/workspaces/{id}/rate_limits` | `.workspaces.rate_limits.list(workspace_id)` | `:workspaces:rate-limits list` |
| Service accounts (*) | `/v1/organizations/service_accounts` | `.service_accounts` - `create`, `list`, `archive` | `:service-accounts create\|list\|archive` |
| Federation issuers (*) | `/v1/organizations/federation_issuers` | `.federation.issuers` - `create`, `list`, `archive` | `:federation:issuers create\|list\|archive` |
| Federation rules (*) | `/v1/organizations/federation_rules` | `.federation.rules` - `create`, `list`, `archive` | `:federation:rules create\|list\|archive` |
| CMEK external keys | `/v1/organizations/external_keys` | `.external_keys` - `create`, `validate` | - |
| Usage and cost analytics (beta) | `/v1/organizations/analytics/usage`, `/v1/organizations/analytics/cost` | `.analytics.usage` - `list`; `.analytics.cost` - `list` | `:analytics:usage list`, `:analytics:cost list` |

(*) OAuth-only: requires an `org:admin` bearer token, not an API key.

Attaching a CMEK external key to a workspace is a workspace update: `client.beta.organization.workspaces.update("<workspace-id>", external_key_id="ekey_...")`.

## Per-Language Naming & Pagination

| Language | Accessor style (list members example) | List behavior |
| --- | --- | --- |
| Python | `client.beta.organization.users.list(limit=10)` | Iterator auto-fetches more pages; `limit` = page size, not total |
| TypeScript | `client.beta.organization.users.list({ limit: 10 })` - camelCase sub-resources: `apiKeys`, `rateLimits`, `serviceAccounts`, `externalKeys` | `for await` auto-pages |
| C# | `client.Beta.Organization.Users.List(new() { Limit = 10 })` | `await foreach (var u in page.Paginate())` auto-pages |
| Go | `client.Beta.Organization.Users.ListAutoPaging(ctx, params)`; org info is `Organization.Get(ctx)` | `.Next()` / `.Current()` auto-pages |
| Java | `client.beta().organization().users().list(params)` with builder params (`UserListParams.builder().limit(10).build()`) | `.autoPager()` auto-pages |
| PHP | `$client->beta->organization->users->list(limit: 10)` | `->pagingEachItem()` auto-pages (0.55.0+); `->getItems()` is one page |
| Ruby | `client.beta.organization.users.list(limit: 10)` | `.auto_paging_each` auto-pages; `.data` is one page |
| Rust | `client.beta().organization().users().list(UserListParams::new().limit(10))`, after `cargo add anthropic --features admin` | `.auto_pager()` auto-pages; `.await` returns one page |
| CLI | `ant beta:organization:users list --limit 10` | On the member, invite, workspace, workspace-member, and API-key lists, `--limit` caps the results (unlike most `ant` list commands, where `--limit` sets the page size and `--max-items` caps - see `shared/anthropic-cli.md`) |
| curl | `GET /v1/organizations/users?limit=10` | One page per request; cursor pagination per the Admin API reference |

The rate-limit lists (`rate_limits`, `workspaces.rate_limits`) also support pagination as of launch - page them like the other list endpoints rather than assuming a single response.

Go param types follow the pattern `anthropic.BetaOrganizationUserListParams` (with `anthropic.Int(10)` for `Limit`); Java params use builders from `com.anthropic.models.beta.organization.*` (e.g. `UserListParams.builder().limit(10).build()`). The Go and Java pagination loops:

```go
users := client.Beta.Organization.Users.ListAutoPaging(ctx, anthropic.BetaOrganizationUserListParams{Limit: anthropic.Int(10)})
for users.Next() {
	user := users.Current() // ...
}
if err := users.Err(); err != nil { /* handle */ }
```

```java
for (var user : client.beta().organization().users().list(params).autoPager()) { /* ... */ }
```

## Examples

Common operations (Python spelling; map to other languages with the table above - every operation follows the same shape in each language):

```python
# Organization info
org = client.beta.organization.retrieve()

# List members (iterator auto-fetches more pages; limit = page size)
for user in client.beta.organization.users.list(limit=10):
    print(f"{user.id}: {user.email} ({user.role})")

# Change a member's role / remove a member
client.beta.organization.users.update("user_...", role="developer")
client.beta.organization.users.remove("user_...")

# Invite someone
client.beta.organization.invites.create(email="user@example.com", role="developer")

# Create a workspace and add a member to it
ws = client.beta.organization.workspaces.create(name="Production")
client.beta.organization.workspaces.members.add(
    ws.id, user_id="user_...", workspace_role="workspace_developer"
)

# Deactivate / rename an API key
client.beta.organization.api_keys.update("apikey_...", status="inactive", name="New Key Name")

# Rate limit reports (optional filters: model=..., group_type=...)
client.beta.organization.rate_limits.list(model="claude-opus-5-6")
client.beta.organization.workspaces.rate_limits.list("wrkspc_...")

# Service accounts + WIF (org:admin OAuth token required)
sa = client.beta.organization.service_accounts.create(name="inference-worker", organization_role="developer")
issuer = client.beta.organization.federation.issuers.create(
    name="github-actions",
    issuer_url="https://token.actions.githubusercontent.com",
    jwks={"type": "discovery"},
)
client.beta.organization.federation.rules.create(
    name="gha-deploy",
    issuer_id=issuer.id,
    # Match claims, not subject_prefix: GitHub writes the subject (sub) in several formats. Values are strings, so
    # quote the IDs (gh api repos/OWNER/REPO --jq '.id, .owner.id'). Keep event_name: outsiders can start some other
    # events on main. Any job started by a push to main matches, so protect main.
    match={"audience": "https://api.anthropic.com",  # the workflow must request this audience
           "claims": {"repository_id": "<repo-id>", "repository_owner_id": "<owner-id>",
                      "ref": "refs/heads/main", "event_name": "push"}},
    target={"type": "service_account", "service_account_id": sa.id},
    workspace_id="wrkspc_...",
    oauth_scope="workspace:developer",
    token_lifetime_seconds=600,
)
# Token exchange needs the service account in the rule's workspace. It is already in the Default Workspace: skip this there
client.beta.organization.service_accounts.workspaces.add(
    sa.id, workspace_id="wrkspc_...", workspace_role="workspace_developer"
)

# CMEK: register, validate, then attach an external key to a workspace
# (on Claude Platform on AWS the client differs and there is no validate step: see Platform Restrictions)
key = client.beta.organization.external_keys.create(
    display_name="prod-key", geo="us",
    provider_config={"type": "aws", "kms_arn": "arn:aws:kms:..."},
)
client.beta.organization.external_keys.validate(key.id)
client.beta.organization.workspaces.update("wrkspc_...", external_key_id=key.id)
```

## Usage and Cost Analytics (beta)

`GET /v1/organizations/analytics/usage` (token and request counts) and `GET /v1/organizations/analytics/cost` (USD) report the organization's history by dimensions such as `model`, `workspace_id`, `api_key_id`, `service_tier`, `product` and `actor`. curl needs `anthropic-beta: analytics-usage-cost-2026-08-24` on every request, and `--globoff` for the `[]` in parameter names; the SDKs and `ant` send the header and fetch further pages for you: in PHP through `pagingEachItem()` and in Ruby through `auto_paging_each`. Full parameters and the migration tables from the older reports: the usage and cost analytics page under Live Docs below. Before the first query:

- **Range:** `starting_at` is required, on or after 2026-01-01 and within the last 456 days; a request spans at most 31 days (24 hours with `1m` buckets), so split longer ranges. Both ends round down to a UTC bucket boundary, or to the hour with no bucket width, so to compare two reads, put both ends on a boundary that neither read moves, such as UTC midnight when one read uses `1d` buckets.
- **Rows, not buckets:** `time_bucket_width` (`1m`, `1h`, `1d`) has no default, and setting it requires `ending_at`; without it, each combination of `group_by[]` values is one row covering the whole range. Rows are ranked by `order_by`, largest first; with a bucket width, `order_by=time` gives a time series, newest bucket first (`order=asc` for oldest first), and empty buckets have no row.
- **Paging:** `limit` counts rows (default 20, max 1,000); the extra rows that splitting `/cost` by `cost_type` or `token_type` adds don't count toward it. With curl, repeat the request with the same parameters and `page=<next_page>` while `has_more` is true. An HTTP 410, from curl or an SDK iterator, means the cursor expired when the data refreshed: start again from the first page.
- **Grouping:** up to five `group_by[]` dimensions; a dimension you don't group by is `null`. `/cost` can also split by `cost_type` and `token_type` (not counted in the five); the legacy cost report's `description` grouping is gone. Every filter works on both endpoints.
- **An empty result isn't always zero spend:** `data` is empty, with `data_refreshed_at: null`, when no data has landed yet for any part of the range. An unknown ID or a misspelled `models[]` value matches nothing instead of returning an error, and so does a filter on `api_key_id`, `workspace_id` or `service_tier` on Claude Enterprise.
- **Freshness:** data typically lands within 4 hours and can take up to 24 hours. Each response's `data_refreshed_at` marks where complete data ends; for stable results, set `ending_at` at or before one you have already seen. Closed months can still be revised; for billed amounts, use the invoice.
- **Cost fields:** `amount` is the cost after discounts and before credits, and `list_amount` the list price, both decimal strings in cents. Requests under a Priority Tier commitment appear on `/usage` (`service_tier: "priority"`) but add zero token cost on `/cost`; the commitment fee isn't in this data.
- **Credentials:** Console organizations use an Admin API key or `org:admin` OAuth token; Claude Enterprise organizations a `read:analytics` key. On Claude Platform on AWS, the IAM actions `ListAccountUsage` and `ListAccountCost` authorize the calls, and each request covers only the workspaces in its endpoint's region. On Claude Models on Google Cloud (Anthropic managed), use the organization-level base URL with the `usageAnalytics.list` (`/usage`) and `costAnalytics.list` (`/cost`) permissions.
- **Legacy Admin API reports:** `GET /v1/organizations/usage_report/messages` and `GET /v1/organizations/cost_report` have no date floor: use them for dates before 2026-01-01 or more than 456 days back. Console organizations have both, Claude Models on Google Cloud (Anthropic managed) only the usage report, and Claude Platform on AWS neither. Their `limit` counts buckets (default 7, 24 or 60, at most 31, 168 or 1,440 for `1d`, `1h` or `1m`), so follow `next_page` while `has_more` is true. Paging can go faster, but repeated polling should stay at about once a minute. For today's tokens, use `usage_report/messages` with `bucket_width=1h` or `1m`: it lags by about 30 minutes, and a bucket appears only after it ends (with `1d` it stops at the last UTC midnight). `cost_report` is daily, stops at the last UTC midnight and, unlike `usage_report/messages`, leaves out Priority Tier costs. So today's dollars come only from `/analytics/cost`, up to its `data_refreshed_at`.
- **Legacy Claude Enterprise reports:** `usage_report`, `cost_report`, `user_usage_report` and `user_cost_report` under `/v1/organizations/analytics/` are legacy too. They share the new endpoints' earliest date, 456-day lookback and 4-to-24-hour data delay, so they don't help with same-day or pre-2026 reads.

## Organization Roles

| Role | Permissions |
| --- | --- |
| `user` | Playground |
| `claude_code_user` | Playground + Claude Code |
| `developer` | Playground + manage API keys |
| `billing` | Playground + manage billing |
| `admin` | All of the above + manage users |

These roles apply to Claude Console organizations. Claude Enterprise organizations have a different set of roles, and the API can assign only `user` and `managed` there. Workspace roles are `workspace_user`, `workspace_developer`, `workspace_admin`, and `workspace_billing`.

## Platform Restrictions

- **Claude Platform on AWS:** only the workspace, CMEK external-key, telemetry destination and usage and cost analytics endpoints work. Requests go through Amazon's gateway, signed with the user's AWS credentials (`shared/claude-platform-on-aws.md`; for destinations, `shared/opentelemetry.md`); Admin API keys and OAuth tokens don't work there. There is no external-key validate endpoint: a key is validated when it's attached to a workspace. Keys can also be registered and attached in the Claude Console. Members, workspace members, invites, API keys, rate-limit reports and the legacy usage and cost reports are unavailable.
- **Claude Models on Google Cloud (Anthropic managed):** most of these endpoints are not offered, and Admin API keys don't work there. The usage and cost analytics endpoints and the legacy usage report (`GET /v1/organizations/usage_report/messages`) go through the organization-level base URL (this platform's docs page in `shared/live-sources.md`) with Google Cloud credentials and `roles/claude.admin`, the only predefined role that grants their permissions. There is no legacy cost report. Register, verify and attach CMEK keys in the Claude Console, and manage workspaces there too.
- **Claude Enterprise (claude.ai orgs):** members and invites, usage and cost analytics, plus Enterprise-only endpoints (groups and group members, read and write; custom-role reads; spend limits; the Claude Enterprise Analytics API), all called with the scoped claude.ai key described at the top of this file. Current SDK releases have them under `client.beta.organization`.

## User Profiles (End-Customer Attribution)

To tag the calls in an existing project, read `shared/user-profiles.md` and follow it instead of this section.

On the Claude API, the `/v1/user_profiles` endpoints take a Developer API key or a token with the `workspace:developer` scope, from a person or service account with the developer role or higher, not an Admin API key. If the code serves end customers (a platform, a gateway, or resold API access), register each one once and attribute its requests, so a safety enforcement action can apply to that customer instead of the whole organization. `POST /v1/user_profiles` returns a `uprof_` ID: store it on your customer record, because the call isn't idempotent. Send the ID as the `anthropic-user-profile-id` header on every request for that customer (on Amazon Bedrock, as a top-level `user_profile_id` body field instead, and only on the models and endpoints that take it: elsewhere it can return a 400); the SDKs and the CLI have a `user_profile_id` argument for this, in each SDK's casing. A company that is your customer gets one profile, not one for each person there. Set `access_type: "passthrough"` for a customer that buys API access from you; leave it out (the default is `application`) for a customer that uses your product. Requests with no profile aren't attributed to any customer.

Amazon Bedrock, Vertex AI and Microsoft Foundry don't have these endpoints. Create the profiles in a Claude API organization (for Bedrock and Vertex AI, one on Claude Platform on AWS also works). Before you send an ID, link your AWS account, Google Cloud project or the organization that holds your Foundry resource to it (on Foundry, only deployments hosted on Anthropic). On Bedrock and Vertex AI a successful response doesn't confirm that the ID matches a profile. Steps, and which Bedrock models and endpoints take the ID: `https://platform.claude.com/docs/en/manage-claude/user-profiles/platforms.md`.

```python
profile = client.user_profiles.create(  # TypeScript: client.userProfiles.create
    name="Example Corp",
    access_type="passthrough",
    external_user_details={"reference_id": "cust-123"},
)
message = client.messages.create(
    model="claude-opus-5-6",
    max_tokens=16000,
    messages=[{"role": "user", "content": "Hello"}],
    user_profile_id=profile.id,
)
```

Full guide: `https://platform.claude.com/docs/en/manage-claude/user-profiles/attribute-requests.md`

---

## Live Docs

| Topic | URL |
| --- | --- |
| Admin API guide | `https://platform.claude.com/docs/en/manage-claude/admin-api.md` |
| Admin API reference | `https://platform.claude.com/docs/en/api/admin.md` |
| Workspaces | `https://platform.claude.com/docs/en/manage-claude/workspaces.md` |
| Rate limits API | `https://platform.claude.com/docs/en/manage-claude/rate-limits-api.md` |
| WIF admin | `https://platform.claude.com/docs/en/manage-claude/wif-admin-api.md` |
| Usage and cost analytics | `https://platform.claude.com/docs/en/manage-claude/usage-cost-analytics-api.md` |
| Legacy usage & cost reports (curl-only) | `https://platform.claude.com/docs/en/manage-claude/usage-cost-api.md` |
