# Agent Design Patterns

This file covers decision heuristics for building agents on the Claude API: which primitives to reach for, how to design your tool surface, and how to manage context and cost over long runs. For per-tool mechanics and code examples, see `tool-use-concepts.md` and the language-specific folders.

---

## Model Parameters

| Parameter | When to use it | What to expect |
| --- | --- | --- |
| **Adaptive thinking** (`thinking: {type: "adaptive"}`) | When you want Claude to control when and how much to think. | Claude determines thinking depth per request and automatically interleaves thinking between tool calls. No token budget to tune. |
| **Effort** (`output_config: {effort: ...}`) | When adjusting the tradeoff between thoroughness and token efficiency. | Lower effort -> fewer and more-consolidated tool calls, less preamble, terser confirmations. `medium` is often a favorable balance. Use `max` when correctness matters more than cost. |

See `SKILL.md` §Thinking & Effort for model support and parameter details.

---

## Designing Your Tool Surface

### Bash vs. dedicated tools

Claude doesn't know your application's security boundary, approval policy, or UX surface. Claude emits tool calls; your harness handles them. The shape of those tool calls determines what the harness can do.

A **bash tool** gives Claude broad programmatic leverage - it can perform almost any action. But it gives the harness only an opaque command string, the same shape for every action. Promoting an action to a **dedicated tool** gives the harness an action-specific hook with typed arguments it can intercept, gate, render, or audit.

**When to promote an action to a dedicated tool:**

- **Security boundary.** Actions that require gating are natural candidates. Reversibility is a useful criterion: hard-to-reverse actions (external API calls, sending messages, deleting data) can be gated behind user confirmation. A `send_email` tool is easy to gate; `bash -c "curl -X POST ..."` is not.
- **Staleness checks.** A dedicated `edit` tool can reject writes if the file changed since Claude last read it. Bash can't enforce that invariant.
- **Rendering.** Some actions benefit from custom UI. Claude Code promotes question-asking to a tool so it can render as a modal, present options, and block the agent loop until answered.
- **Scheduling.** Read-only tools like `glob` and `grep` can be marked parallel-safe. When the same actions run through bash, the harness can't tell a parallel-safe `grep` from a parallel-unsafe `git push`, so it must serialize.

**Rule of thumb:** Start with bash for breadth. Promote to dedicated tools when you need to gate, render, audit, or parallelize the action.

---

## Anthropic-Provided Tools

| Tool | Side | When to use it | What to expect |
| --- | --- | --- | --- |
| **Bash** | Client | Claude needs to execute shell commands. | Claude emits commands; your harness executes them. Reference implementation provided. |
| **Text editor** | Client | Claude needs to read or edit files. | Claude views, creates, and edits files via your implementation. Reference implementation provided. |
| **Computer use** | Client or Server | Claude needs to interact with GUIs, web apps, or visual interfaces. | Claude takes screenshots and issues mouse/keyboard commands. Can be self-hosted (you run the environment) or Anthropic-hosted. |
| **Code execution** | Server | Claude needs to run code in a sandbox you don't want to manage. | Anthropic-hosted container with built-in file and bash sub-tools. No client-side execution. |
| **Web search / fetch** | Server | Claude needs information past its training cutoff (news, current events, recent docs) or the content of a specific URL. | Claude issues a query or URL; Anthropic executes it and returns results with citations. |
| **Memory** | Client | Claude needs to save context across sessions. | Claude reads/writes a `/memories` directory. You implement the storage backend. |

**Client-side** tools are defined by Anthropic (name, schema, Claude's usage pattern) but executed by your harness. Anthropic provides reference implementations. **Server-side** tools run entirely on Anthropic infrastructure - declare them in `tools` and Claude handles the rest.

---

## Composing Tool Calls: Programmatic Tool Calling

With standard tool use, each tool call is a round trip: Claude calls the tool, the result lands in Claude's context, Claude reasons about it, then calls the next tool. Three sequential actions (read profile -> look up orders -> check inventory) means three round trips. Each adds latency and tokens, and most of the intermediate data is never needed again.

**Programmatic tool calling (PTC)** lets Claude compose those calls into a script instead. The script runs in the code execution container. When the script calls a tool, the container pauses, the call is executed (client-side or server-side), and the result returns to the running code - not to Claude's context. The script processes it with normal control flow (loops, filters, branches). Only the script's final output returns to Claude.

| When to use it | What to expect |
| --- | --- |
| Many sequential tool calls, or large intermediate results you want filtered before they hit the context window. | Claude writes code that invokes tools as functions. Runs in the code execution container. Token cost scales with final output, not intermediate results. |

---

## Scaling the Tool and Instruction Set

| Feature | When to use it | What to expect |
| --- | --- | --- |
| **Tool search** | Many tools available, but only a few relevant per request. Don't want all schemas in context upfront. | Claude searches the tool set and loads only relevant schemas. Tool definitions are appended, not swapped - preserves cache (see Caching below). |
| **Skills** | Task-specific instructions Claude should load only when relevant. | Each skill is a folder with a `SKILL.md`. The skill's description sits in context by default; Claude reads the full file when the task calls for it. |

Both patterns keep the fixed context small and load detail on demand.

---

## Long-Running Agents: Managing Context

| Pattern | When to use it | What to expect |
| --- | --- | --- |
| **Context editing** | Context grows stale over many turns (old tool results, completed thinking). | Tool results and thinking blocks are cleared based on configurable thresholds. Keeps the transcript lean without summarizing. |
| **Compaction** | Conversation likely to reach or exceed the context window limit. | Earlier context is summarized into a compaction block server-side. See `SKILL.md` §Compaction for the critical `response.content` handling. |
| **Memory** | State must persist across sessions (not just within one conversation). | Claude reads/writes files in a memory directory. Survives process restarts. |

**Choosing between them:** Context editing and compaction operate within a session - editing prunes stale turns, compaction summarizes when you're near the limit. Memory is for cross-session persistence. Many long-running agents use all three.

---

## Caching for Agents

**Read `prompt-caching.md` first.** It covers the prefix-match invariant, breakpoint placement, the silent-invalidator audit, and why changing tools or models mid-session breaks the cache. This section covers only the agent-specific workarounds for those constraints.

| Constraint (from `prompt-caching.md`) | Agent-specific workaround |
| --- | --- |
| Editing the system prompt mid-session invalidates the cache. | Append a `{"role": "system", ...}` message to `messages[]` instead (no beta header; on supporting models - see `prompt-caching.md` § Mid-conversation system messages). The cached prefix stays intact, and the model treats it as an operator-authority instruction rather than user text. On models that don't support it, fall back to a `<system-reminder>` text block in the user turn. |
| Switching models mid-session invalidates the cache. | Spawn a **subagent** with the cheaper model for the sub-task; keep the main loop on one model. On Managed Agents that is a `multiagent` roster entry - see `managed-agents-multiagent.md`. |
| Adding/removing tools mid-session invalidates the cache. | Use **tool search** for dynamic discovery - it appends tool schemas rather than swapping them, so the existing prefix is preserved. |

For multi-turn breakpoint placement, use the combination in `prompt-caching.md` § Automatic vs explicit breakpoints: one explicit breakpoint on the static system prefix plus top-level automatic caching for the conversation tail (where automatic caching is available).

---

For live documentation on any of these features, see `live-sources.md`.
