# Cost Optimization - Cutting Spend per Completed Task

> **If you arrived via `/claude-api cost-optimize`:** this is the right file. Execute the steps below in order rather than summarizing the guide back to the user - presenting the profile, the ranked plan, and the findings IS part of the execution. Start with Step 0 (establish scope, quality bar, and baseline), and finish with Step 4's two deliverables: the cost profile and the changes.

API spend is optimized in units of **cost per completed task, not cost per token**. A model with a higher sticker price can be the cheaper option if it finishes the job in fewer turns, and a cheaper model that fails still bills its tokens, then the retry, then whatever the failure costs downstream. Every judgment below reads cost and quality together.

The levers divide into two kinds, and the order of the steps is load-bearing:

- **Free wins** - prompt caching, input-token hygiene (including a prompt audit), loop hygiene, output-token hygiene, batch processing - lower what you pay without lowering output quality. They go first, and caching stays on permanently.
- **Tradeoffs** - budgets, effort, model choice, multi-model architectures - exchange cost for intelligence. They go last, because each one changes what the model can do, and overshooting costs quality that the free wins never touch.

**Where this workflow sits**: the `prompt-audit` subcommand (`shared/prompt-audit.md`) audits the prompt surface (prompts, skills, tool descriptions) alone; this workflow is the holistic cost pass - request shape, caching, loop structure, output, batching, effort, model - and runs that audit as one sub-lever of input hygiene (§ 2.2) rather than restating its patterns; and once the project has an eval, the levers become a hillclimb - one change at a time against the eval, keep or revert (Step 3). When response time rather than spend is the constraint, `latency-optimize` (`shared/latency-optimization.md`) is the sibling workflow; several levers here add latency (batch above all, and re-running failures at higher effort), so when both matter, report seconds beside dollars.

Measured expectations below give the direction and rough size of each effect from Anthropic's published runs (sources at the end); the per-model figures live on those pages and change with each model release, so most are not restated here. They are directional, not guarantees - the validation loop in Step 3 is what makes a number true for this project - and fetching the Pricing and Cost Optimization pages is a required step, not background (Step 0 -> Fetch before you size). For measured figures, wherever a fetched page differs from what is quoted here, the page wins. For which history edits are valid, the Preserved thinking page governs (§ 2.1); the cost guide's and the cookbook's client-side prune recipes do not account for it.

---

## Step 0: Establish scope, quality bar, and baseline

**First, establish three things - from the request and the repository where they answer it, and from the user where they don't.** Unlike the prompt audit, this workflow is interactive by design: when context for a lever is missing, or a step would spend real money, work through it with the user rather than assuming. It is not expected to one-shot the audit. State all three at the top of the report (the baseline value itself may read "pending Step 1" at first).

1. **Scope.** If the request names files or directories, that is the scope. Otherwise it is every place the project calls the Claude API - request builders, agent loops, batch jobs. Note distinct traffic classes (an interactive path and a nightly job are different workloads even on one key): the profile, the ranking, and every validation later run per class, and "cost per task" means nothing blended across classes. **Also establish which platform** the code targets (first-party Anthropic API, Claude Platform on AWS, Claude Models on Google Cloud (Anthropic managed), Bedrock, Vertex, or Foundry) - feature availability varies, and it filters which levers are even on the table.
2. **Quality bar.** Find the project's eval, test suite, or outcome checks for its LLM calls. If none exists, say so prominently in the report: without one, savings cannot be told apart from regressions. Do not stop - free wins are safe to propose regardless - but mark every tradeoff lever "needs an eval before applying", and ask the user what outcome check they can provide. An eval only validates the traffic class it covers: mark levers on uncovered paths the same way. If the only check is the user's own manual review, it gates free wins - it never clears a tradeoff. The full no-eval endgame - including a minimal eval recipe that unblocks tradeoffs - is in Step 3.
3. **Baseline cost per task.** The baseline is whatever honest number is cheapest to obtain, in this order:
   - **From history, free**: with Step 1's usage and cost reports, compute the baseline from them - the reports supply the dollars, but the per-task denominator must come from the user or the application's own logs; or roll up the application's own logged `usage` objects per task, not per request - four token counts, each at its own rate: regular input, cache writes (1.25x input for the 5-minute duration, 2x for 1-hour), cache reads (a fraction of base input that differs by model), and output - multiplier structure as published on the pricing page; take the values from it when you fetch the rates, not from memory.
   - **From a baseline run, paid**: run the project's eval (or, with no eval, replay a representative sample of real requests) and roll up the same way. This spends real API money: state the expected cost - from Step 1's token estimates and live pricing, and "estimated - pending Step 1" is an acceptable first answer - **and get the user's approval before running it.** If the user declines the spend, estimate the baseline from the code and any bill figure they can read off the Console, label it an estimate, and continue.

   **Fetch before you size - this gates every rate and every measured figure in the audit.** Before any dollar amount, multiplier, or published figure is written into the report or into code, fetch two rows from `shared/live-sources.md`: **Pricing** (per-model rates and multipliers) and **Cost Optimization** (current measured expectations and the starting-model recommendation). Fetch both in one turn. When a lever that edits conversation history, `system`, or `tools` (§ 2.2, § 2.3, a model switch) enters the shortlist, also fetch the Preserved thinking page (URL in § 2.1) before proposing its diff, for which models run the check and what a failed check does on each. Record in the report which pages were fetched and when, so a reader can see it happened, and cite the fetched page beside each figure taken from it. Remembered rates or figures, for any model, are not a source. If a fetch fails, say so in the report. For rates: with Step 1's usage and cost reports, derive effective realized rates by dividing `GET /v1/organizations/analytics/cost` amounts (cents) by `/usage`'s matching token counts over the same range, with both ends on UTC midnights and `ending_at` at or before the earlier of the `data_refreshed_at` values the two endpoints have returned. Group both reads by `model` and `service_tier`, plus `context_window`, `speed` and `inference_geo` where prices differ by them. Group `/cost` also by `token_type`; each of its values is the name of the matching `/usage` field. Drop the `priority` rows: their token cost reads zero. On seat-based Claude Enterprise plans, both endpoints reflect usage credits only; ask the user for rates if you can't derive them. For a model whose prices change with prompt length (the Pricing page's long context pricing), check the derived rate against the Pricing page before using it. Without those reports, ask the user for the current rates. For measured expectations: size them in relative buckets with no figures. Only if none of these is available and the user still wants a number may one appear, and then labeled "unverified - from memory" every place it appears.

   For counting tokens in prompts and files, see `shared/token-counting.md` (`count_tokens` returns the count without running inference). Sanity-check an estimated baseline against any known monthly bill: divergence usually means multi-turn history growth the single-turn estimate missed.

## Step 1: Profile where the tokens go

The profile can be measured or estimated. Measure when the organization's access allows it; fall back to reading the code. Either way, the levers that pay are decided by the workload's shape, not by the list of what exists.

### Measure it - the Usage and Cost Analytics API (preferred)

If the user has a credential for the **Usage and Cost Analytics API** (which one depends on the organization type and platform: `shared/admin-api.md` -> Usage and Cost Analytics; individual accounts have none), pull the real numbers instead of estimating. These are report reads, not model calls - they consume no tokens. Read `shared/admin-api.md` -> Usage and Cost Analytics before the first query: its date limits, row paging and empty-result rules shape every read below. Full parameters and response schemas: the **Usage and Cost Analytics API** URL in `shared/live-sources.md`.

- **Token profile**: `GET /v1/organizations/analytics/usage` with `group_by[]=model`, `time_bucket_width=1d`, a `starting_at` and `ending_at` on UTC midnights, and `limit=1000` (omit the bucket width for one row per model over the whole range; other dimensions include `api_key_id`, `workspace_id`, `service_tier`, and `context_window`). Each row splits into exactly the quantities the levers below act on: `uncached_input_tokens`, `cache_read_input_tokens`, `cache_creation.ephemeral_5m_input_tokens` / `ephemeral_1h_input_tokens`, and `output_tokens`.
- **Dollar profile**: `GET /v1/organizations/analytics/cost` over the same range, with `group_by[]=model`, `group_by[]=cost_type` and `group_by[]=token_type`, summing `amount` (cents; what it includes: Cost fields in `shared/admin-api.md`). `token_type` shows the cache split in dollars; add `service_tier` to see what already batches. `web_search`, `code_execution` and `session_usage` come back as their own `cost_type` rows.
- Caveats by platform: on Claude Platform on AWS, each request covers one region's workspaces, so query every region the code uses and add them up. A Claude Enterprise organization can't split by API key, workspace or service tier, so the per-key, per-workspace and batch-share reads don't apply there, and on a seat-based plan, both endpoints reflect usage credits only. The Usage and Cost Analytics page does not list Amazon Bedrock, Vertex AI, or Microsoft Foundry traffic: if the code targets one of those, do not assume these reports cover it - ask whether that traffic shows up in an organization whose usage reports the user has a credential for, and otherwise profile from the application's logged `usage` objects or the platform's own billing view.

The measured profile answers directly: the real cache hit rate (`cache_read_input_tokens` against uncached input), how much traffic already rides the batch tier, the input/output balance, and where spend concentrates by model, key, and workspace. **Check that the measured footprint plausibly matches the audited code** (same models, a believable order of magnitude): the report covers the whole organization, and a key shared across projects blends their traffic - making per-project reads, including Step 3's post-cutover confirmation, unattributable. On a mismatch, reconcile against the code estimate, narrow both endpoints' reads with `products[]` (`messages_api`, `message_batches_api`, `managed_agents_api`; the organization's figures also include Claude Code and Console use) and with `api_key_ids[]` / `workspace_ids[]` where the separation exists, and recommend per-project keys or workspaces as a measurement prerequisite where it doesn't. A `products[]` filter keeps only rows attributed to those products: rows with no product and traffic attributed to a different product are left out, so check the filtered total against an unfiltered one. Optimization effort follows the audited scope's spend, not the org blend.

### Estimate it from the code

Without those reports (no credential for them, or traffic on a cloud platform they do not cover) - and even with them, for the structural facts no usage report can show - read the request-building code:

> **Per-model defaults, parameter support, and per-platform feature availability change across releases.** For any "what happens when `thinking`/`effort` is omitted", "does this model accept `effort`", "what levels does it support", or "is this feature available on Bedrock/Vertex/Foundry" question, read the answer from SKILL.md -> Thinking & Effort, `shared/models.md`, or `shared/platform-availability.md` (or the live Models API) - never assume, and never encode the answer in this guide.

- **Prefix**: how large are the system prompt and tool schemas, and is anything dynamic (timestamps, request IDs) interpolated into them?
- **Reference material**: is documentation or a manual inlined into every request?
- **Tools**: how many schema tokens, and does every request need every tool?
- **Loop**: how many turns deep, and do bulky tool results accumulate across them?
- **Dynamic workflows** (Managed Agents): does the agent start workflow runs? The workflow it writes starts the run's agents, which spend tokens: read it before you change the agent or the user's code (reading it is a paid model call, under the standing approval rule; see `shared/managed-agents-multiagent.md` § Dynamic workflows -> Reading the workflow the agent wrote).
- **Media**: are images, PDFs, or large files entering the context at full size?
- **Output**: how long are visible responses, and what is `max_tokens` set to?
- **Model and effort**: which model, which effort, and was either ever swept against an eval? Look up what the model does when both are omitted (SKILL.md -> Thinking & Effort) - an unset default that runs thinking is a hidden output-token line item, and because default effort differs by model, an unset `effort` can run a level higher or lower after a model change. Note too whether the model is a generation or two behind the current one in its tier - moving up is a lever (§ 2.7).
- **Caching**: are there `cache_control` breakpoints already, and what do `cache_read_input_tokens` / `cache_creation_input_tokens` show in practice?
- **Latency tolerance**: is a user waiting on every response, or can some work batch?
- **Price modifiers**: does any request set `speed`, `inference_geo`, or another parameter billed at a premium over the standard rate (rates: the Pricing URL in `shared/live-sources.md`)? If a meaningful share of responses end in `stop_reason: "refusal"`, size that as its own line item - some refusals are billed (`shared/model-migration.md` -> `refusal` stop reason). The token counts alone show neither.

### Ask for the app's own usage logs first

Before ranking on estimates, **ask the user whether the application already logs `response.usage` per request** - and if so, to paste a representative day's worth. That turns cache hit rate, the input/output split, and thinking-token spend from guesses into measurements at zero API cost, and it decides which tier of the ranking table below applies. Two fields sharpen it where the response carries them: `usage.output_tokens_details.thinking_tokens` meters thinking spend directly, and a request that runs a server-side step such as compaction itemizes that step's tokens under `usage.iterations` - sum the iterations rather than reading the top-level counts alone. If the app doesn't log usage yet, note that adding it is itself a free-win diff (Step 3) and proceed on the code estimate.

**Estimating cache hit rate without usage data.** If the app logs request timestamps, simulate the TTL walk: sort timestamps, count a hit whenever the gap to the previous request is <= TTL (reads refresh the entry), and run it for each cache TTL the platform offers (see `shared/prompt-caching.md`) - the difference between durations is the longer-TTL lever's ceiling on the user's real traffic. If only aggregate volume is known, approximate with Poisson arrivals: hit rate ~ `1 - e^(-lambda·TTL)` where lambda is requests per second. Either beats comparing average gap to TTL, which ignores burstiness.

### Rank the levers

Before touching code, size each lever the profile makes applicable so the shortlist can be ordered. **How you quote the size depends on what data you have** - an estimate and a measurement must not look the same in the report:

| Data available | Quote each ceiling as |
|---|---|
| Step 1's usage and cost reports | **Dollar range**, labeled `measured` |
| App-side `usage` logs, or a user-reported bill total only | **% of current bill**, with dollars only as a parenthetical "(~ $Y at your reported $X/mo)" - the % is the claim; the $ is the user's own arithmetic |
| Neither (pure code read) | **Relative buckets** - "largest / medium / small", or an order-of-magnitude band - no specific figures |

**Before sizing, drop any lever the target platform doesn't support** (`shared/platform-availability.md` is the single source of truth - do not assume 1P availability carries to Bedrock, Vertex, Foundry, Claude Platform on AWS, or Claude Models on Google Cloud (Anthropic managed)). A lever that can't ship on the user's platform isn't worth ranking; list it under "skipped" with the availability reason instead.

Within whichever unit applies, size each lever from the measured (or estimated) spend components and the measured expectations described in Step 2 and quantified on the Cost Optimization page - use the copy fetched in Step 0 for any per-model figure (if that fetch failed, carry the ceiling as a relative bucket) - for example:

- **Caching ceiling**: the spend on input that is shared and byte-stable across requests - the would-be prefix - re-billed at the cache-read rate of the model in use - a fraction of base input that differs by model (the Pricing URL in `shared/live-sources.md`; `shared/prompt-caching.md` § API reference carries the break-even arithmetic). Blend the measured `uncached_input_tokens` with the code profile here: unique per-request payload can never cache, so on a workload that is mostly payload (or already well cached) this ceiling is honestly small. Sanity-bound the result against the published agent-loop range (a several-fold reduction at high hit rates - current figures: the Cost Optimization URL in `shared/live-sources.md`).
- **Batch ceiling**: 50% of the spend on standard-tier traffic that no one is waiting on. The model-grouped profile cannot see that split - segment first: group by `service_tier` to find what already batches, use a finer `time_bucket_width` to spot scheduled spikes, and ask the user which traffic can wait.
- **Input-hygiene ceiling**: the share of input spend going to reference material, tool schemas, or oversized media that the § 2.2 levers would remove or defer.
- **Effort/model ceiling**: the published tradeoff curves (the Cost Optimization page) applied to the biggest spend concentrations - carried as a range, since the quality cost is unknown until the eval runs.

Ceilings that claim the same tokens (caching an inlined document versus deleting it) are mutually exclusive: compute each ceiling unconditionally, rank, then deflate each for its overlap with the levers above it, so the shortlist can never sum past the bill.

Present the ranked shortlist with the profile evidence behind each number - labeled as ranked by savings ceiling, not application order (Step 2's § 2.x numbering decides the sequence) - and say where the list stops: a lever whose ceiling is a small fraction of the bill - or would not repay the approved runs and effort needed to validate it - does not earn an eval cycle, and most levers will not earn a place on any given workload (the "Workload shape -> lever" table near the end of this file is the map for matching profile to levers). On a small bill the honest shortlist may be empty: "nothing here is worth changing" is a successful finding, not a failure - report it plainly. Expected savings are planning numbers, not results - Step 3's measurements are the results.

## Step 2: Work the levers in order

Free wins may be applied directly when the request asked for edits (a bare subcommand invocation has not asked - propose). Tradeoff levers (2.6 onward) are always presented with their measured quality cost and applied only on the user's explicit acceptance - never trade accuracy for cost silently. And every run that exercises the model - the baseline, each lever's validation pass - spends real API money: get explicit approval before each one, with the expected cost, or once as a Step 3 measurement budget that covers them.

Pricing multipliers quoted below (cache write rates, batch discount) are current as of writing - confirm against the Pricing URL in `shared/live-sources.md` before computing any ceiling. The cache-read rate differs by model and is deliberately not quoted here.

### 2.1 Prompt caching - first, and it stays on

Every turn of an agentic task resends the entire growing conversation - system prompt, tool definitions, every prior turn - so a 40-turn task sends its first turn 40 times and task cost grows with roughly the square of turn count. Caching does not stop the resending; it reprices everything already cached to the model's cache-read rate, a small fraction of base input.

For design and placement - the prefix-match invariant, classifying inputs by stability, breakpoint patterns, the anti-pattern table - **read `shared/prompt-caching.md` and follow its workflow**; do not improvise `cache_control` markers. Points that matter specifically for cost:

- **Measured expectation**: the largest single lever on every model and benchmark Anthropic measured - it cut agent-loop cost several-fold at high hit rates.
- **Explicit breakpoints when many independent conversations share a static prefix** (or prefix layers change at different rates). Automatic caching only amortizes within one conversation; in the cookbook's worked example, one explicit breakpoint on the static system prefix roughly halved cost per task across a queue of independent tasks. The robust shape for agent loops - one explicit breakpoint on the static prefix plus top-level automatic caching for the tail - and the cases where automatic alone is a pure surcharge are in `shared/prompt-caching.md` § Automatic vs explicit breakpoints.
- **Use the 1-hour cache duration when the loop waits on humans between turns.** It writes at 2x instead of 1.25x, so it pays only through the misses it prevents, and on gaps longer than an hour it costs more than the default. Decide from the distribution of start-to-start gaps between requests (generation time counts against the TTL), not their average - the table in `shared/prompt-caching.md` § Choosing the TTL, which also covers the `max_tokens: 0` keep-alive that can beat the longer duration for pauses well short of an hour, more so where the model's cache reads are cheapest.
- **Audit for mid-task cache-breakers**: dynamic content above a breakpoint; changing `thinking` or top-level `effort` between requests (treat either as starting the cache over - `shared/prompt-caching.md` § Invalidation hierarchy); setting or changing a structured-output format; switching `speed`; changing a task budget mid-task; every context-editing pass; a thinking block the API drops (the messages cache changes from that block onward); switching models mid-conversation (caches are per-model).
- **Not breakers, and where to put a change that is one**: setting effort explicitly to the model's default is the same as omitting it; a per-message effort change keeps the cache only where the model and the `thinking` setting the code sends both accept it, and returns a 400 otherwise (which models and settings: the **Per-message Effort** URL in `shared/live-sources.md`); and most edits to `system` or `tools` have an append-only form that keeps the prefix: a mid-conversation system message (a `role: "system"` message inside `messages`) instead of editing `system`, `tool_addition` / `tool_removal` blocks instead of editing `tools`, and a turn-scoped reminder (`clear_at`) for text that should not persist. The table in `shared/prompt-caching.md` § Invalidation hierarchy lists each with its model availability. When a model or top-level effort change is wanted anyway, make it where the cache is already going to break: on the first request after a compaction (not the one that triggers it), or between conversations.
- **On models that run the preserved-thinking check, an edit to `system`, `tools`, or earlier messages breaks the model's earlier reasoning as well as the cache.** Each thinking block is tied to the conversation that produced it, and the edits that invalidate it are the same edits that restart the cache, so one discipline serves both: keep `system` and `tools` fixed for the session and treat `messages` as append-only. `cache_control` markers, `effort`, `max_tokens`, and `tool_choice` are outside the check. A diff that moves content out of `system` or `tools` is still an edit for conversations in flight when it deploys: have the diff keep sending the stored `system` and `tools` bytes to those conversations and the new bytes to new conversations only. Where the harness cannot do that, say in the report that in-flight conversations take one cold miss and, where the check is enforced, are rejected until their thinking blocks are dropped (next bullet).
- **What an invalid edit costs**: by default the request is rejected where the check is enforced. Opting into dropping the failing blocks instead (the Preserved thinking page has the field, and the beta header that both it and the response's list of dropped blocks need) leaves them unbilled, but the session can still cost more, because the model may think again to rebuild them. Which models are checked and what a failed check does change with releases - read it from that page (`https://platform.claude.com/docs/en/build-with-claude/preserved-thinking/prefix-checks.md`), never from this guide - and hand off to the `preserved-thinking-migration` subcommand (`shared/preserved-thinking-migration.md`) to find and fix a harness's edits.
- **Short prefixes**: the minimum cacheable prefix is per-model, so after any model change re-check whether a short prompt still caches, or now does - table in `shared/prompt-caching.md` § API reference.
- **Verify from usage, not from code review - and re-verify after every prompt-assembly change**: on a warmed-up loop, `cache_read_input_tokens` should dominate regular `input_tokens`, and `cache_creation_input_tokens` should be roughly one turn's worth, not the whole conversation (the Cost Optimization page gives the current bar for how much of its input a healthy loop reads from the cache). If it isn't, hunt for a cache-breaker with the healthy-loop signature in `shared/prompt-caching.md` § Verifying cache hits - unless the workload's input is mostly unique per-request payload (which can never cache), or the misses are concurrent-batch artifacts (§ 2.5); neither is a breaker, and neither has a fix. To localize the breaker, reach for cache diagnostics first where the platform has it (availability in `shared/platform-availability.md`): include a `diagnostics` object on every request (`previous_message_id: null` on the first, the previous response's `id` after that), and the response's `diagnostics` object names where the two requests diverged - no payload logging needed. The Cache diagnostics page (`https://platform.claude.com/docs/en/build-with-claude/cache-diagnostics.md`) has the current shape. On other platforms, fall back to the payload-diff method in `shared/prompt-caching.md` § Verifying cache hits.
- **The cache probe, when there is no usage history to read**: a scratch script for the project's own stack that sends one representative request twice, byte-identical; prints all four usage meters (`input_tokens`, `cache_creation_input_tokens`, `cache_read_input_tokens`, `output_tokens`) for both; and exits non-zero if the second request's `cache_read_input_tokens` is zero. Ship it alongside the caching diff so the user can run the before/after themselves. It spends real tokens and may execute the project's tools - run it only under the standing approval rule, and point it at a scratch environment if the request's tools mutate state.

### 2.2 Input tokens - progressive disclosure

Send the model what the task needs, let it fetch the rest. Each sub-lever has a skip-when; the caveat at the end of this section governs all of them.

- **Large reference document in every prompt** -> move it behind a tool or skill so the model retrieves sections on demand. Skip when most calls consult most of it anyway - a document in the cached prefix is cheap - or when the eval shows misses on cases that hinge on rules the model now has to go looking for.
- **Tool recaps in the system prompt** -> delete them. Tool schemas already render into the request; prose restating them only inflates the prefix.
- **Many or heavy tool schemas** -> tool search with `defer_loading` on rarely-used tools, so definitions load only when needed. Pays once schemas run past roughly 10K tokens (MCP servers reach that fast); below that the search step is overhead. Measurement gotcha: the token-counting endpoint rejects server tools - read billed input off a `max_tokens: 1` request instead (a paid, if tiny, model call: it sits under the standing approval rule).
- **Images and PDFs at full resolution** -> pre-downscale to what the task needs. Vision inputs are tokenized by pixel area at roughly one token per 28×28 patch, so cost scales with resolution, not information content; 1280×720 is a safe default that caps an image near 1,200 tokens (current formula - verify via the Vision docs in `shared/live-sources.md`).
- **Large tables and artifacts inlined** -> Files API plus code execution: mount the file, let the model compute in the sandbox, and only the answer enters context. Skip when there is nothing to extract or compute - the sandbox round-trip only adds tokens (and sandbox container time bills hourly beyond a free allowance).
- **Fetched web pages** -> dynamic filtering in the web fetch tool keeps boilerplate out of the context.
- **The same passage printed more than once in one search result** (one list per sub-query) -> print each passage once, tagged with the queries that returned it, and keep the label the model cites it by. Don't swap a repeat for a pointer ("already shown above"): the model may search again or drop facts it needed. Leave results from earlier turns as they are. Skip when repeats are a small share of input tokens.
- **Chained tool calls whose intermediates don't matter** -> programmatic tool calling runs the calls from code so only the filtered result enters context; its documentation reports 24% fewer input tokens on agentic search benchmarks, with a higher score.
- **Broad data-dump tools** -> prefer narrow accessors (`get_policy(claim_id)` over `get_all_policies()`), and give list tools `limit`/`fields`/`date_range` parameters.
- **Unbounded user-supplied input** -> the token-counting endpoint as an ingestion gate (`shared/token-counting.md`): count first, then truncate, summarize, or route oversize payloads to the Files API.
- **The prompt text itself** -> run the `prompt-audit` subcommand (`shared/prompt-audit.md`) as part of this step; its pattern tables are the reference for dated prompt text (this guide deliberately does not restate them), and its report and proposed diff fold into this workflow's deliverables. Skip when the prompt surface is small and recently audited. Prompts written for an older model make a newer one over-work: in Anthropic's support-desk evaluation, prompts carried over unaudited cost noticeably more per ticket on the newer model for no change in accuracy, and the audited versions were cheaper and, in one migration, more accurate (current figures: the Cost Optimization URL in `shared/live-sources.md`).

**Caveat for the whole section**: a smaller prefix is not automatically a cheaper task. Deferring context means the model may spend discovery turns fetching what it previously read inline. Validate against the eval - on the cookbook's workload, wrapping the manual in a tool matched the explicit-breakpoint config on cost and gave back accuracy. These changes edit `system` or `tools`, so apply them to new conversations only where the harness can, and otherwise say in the report what a conversation already in flight pays when they deploy: a restarted cache and, on models that run the preserved-thinking check, invalid thinking blocks in its history (§ 2.1). Tools declared up front with `defer_loading` are the form that stays valid.

### 2.3 Agent-loop hygiene - keep long loops from compounding

Only relevant when the profile shows deep loops with bulky accumulating results; short loops never trigger these and the added machinery is pure overhead.

- **Context editing** (clearing old tool uses or thinking) **is a context-window tool, not a savings lever.** Every clearing pass rewrites the cached conversation, which works against prompt caching - in the run measured for the platform docs, context editing cost more than it saved. Use it to make room in the window; set the trigger high enough that clears stay infrequent, and clear in a few large batches rather than every turn (`clear_at_least` sets the minimum a clear must remove, so a clear is skipped unless it removes enough to be worth the cache write). On models that run the preserved-thinking check it is also the safe way to clear: the check compares the conversation as sent, so server-side clearing and compaction do not count as edits, where the same trim done client-side does.
- **Compaction** (the server-side summarize-and-continue edit) pays only in sessions long enough to need it; on the long run measured for the platform docs it took roughly a third off the bill, and on the short run it saved nothing. Where the platform offers on-demand compaction the docs prefer it to the token-threshold form (status and platforms: the **Compaction** URL in `shared/live-sources.md`). A custom `instructions` string replaces the default summarization prompt rather than adding to it, so write it to keep the task-critical state the default would have kept; and the summarization call is billed like any other request (it shows under `usage.iterations`).
- **Client-side pruning at natural boundaries - gated on models that run the preserved-thinking check**: collapsing bulky tool results to one-line extracts when a work phase completes rewrites earlier turns. On those models (the Preserved thinking page says which - URL in § 2.1) that invalidates every later thinking block, and the `preserved-thinking-migration` guide lists it as having no workaround (`shared/preserved-thinking-migration.md` § Severity tiers). There, size tool results and images before the first request that carries them and clear later through the server-side edits above; client-side, what stays valid is a compaction that replays nothing earlier (one summary message), or a prune after which the client drops every later thinking block, at the cost of that reasoning. Elsewhere the prune works as before: keep the message array byte-identical between prunes so each prune is one cold cache miss rather than a new miss every turn.
- **Subagents for self-contained bulky steps**: a nested loop absorbs its own heavy tool results and hands back one line, optionally on a cheaper model. Skip when the deciding model needs the intermediate context to judge well - and note the subagent starts a fresh prefix with no cache shared with the parent.

### 2.4 Output tokens

- **`max_tokens` is a backstop, not a tuning knob.** The model never sees it; hitting it cuts the response off mid-thought with `stop_reason: "max_tokens"`. In Anthropic's coding runs a tight cap cut off a large share of attempts, few of them solved - capped runs spent less per attempt and bought proportionally fewer solves, so cost per solved task didn't improve. Set it to 64,000 for agentic work (also the published starting point at `xhigh` or `max` effort; up to the model's maximum output, listed in `shared/models.md`, where a single cut-off attempt is costly), stream responses that large, and treat `stop_reason: max_tokens` as a failed attempt rather than retrying at the same cap. Before setting it, check the target model's section of the Effort page (the **Effort Parameter** URL in `shared/live-sources.md`): a `max_tokens` value recommended there replaces the 64,000.
- **To shorten visible responses**, specify the exact output shape in the prompt, ideally with an example. To shorten reasoning, that is the effort parameter (§ 2.6) - not `max_tokens`, and not switching thinking off unchecked: some current models reject a disabled or budgeted `thinking` configuration with a 400, so read SKILL.md -> Thinking & Effort for the target model before proposing any `thinking` change. Where thinking is always on, effort is the main control over thinking spend, and a workload that ran without thinking can bill more output tokens after moving there.
- **Stop sequences as content-aware early exits**: register a sentinel the model emits when it cannot proceed (for example `<CANNOT_REVIEW>`), so it stops instead of spending tokens explaining.

### 2.5 Batch processing

50% off **every token in the request, including cache reads and writes** - the discounts stack. The second-largest free lever after caching for unattended agent work - evaluation runs, backfills, scheduled jobs.

- Results arrive asynchronously within 24 hours; that window is an expiry, not an SLA. Keep user-facing work synchronous.
- Batch requests are single-shot - no mid-batch tool loop. A tool loop can sometimes be flattened into one batchable request by pre-fetching its inputs up front; in the cookbook's worked example that ran at roughly half the interactive config's cost, but it is an architecture decision, not a parameter - it changes how the model reasons (the flattened run held its pass rate less firmly), and cache hits inside a concurrent batch are best-effort.
- Not available for Managed Agents sessions (current mechanics and availability: the **Batch Processing** URL in `shared/live-sources.md`).

### 2.6 Effort and budgets - the first tradeoffs

From here down, every lever trades capability for cost. Sweep on the eval, one change at a time.

- **Sweep effort before touching the model** (on models that expose an effort parameter - check `shared/models.md` or the **Effort Parameter** URL in `shared/live-sources.md`). Use only the levels the model accepts with the `thinking` setting the code sends - some settings reject the top levels with a 400 (read that model's whole row in SKILL.md -> Thinking & Effort, not only its Effort levels cell). Effort scales thinking and tool-call depth without changing the model. Test each level in a separate session - changing top-level effort mid-session invalidates the cache and distorts the comparison. Sweep mechanics that keep the comparison honest:
  - Cells are byte-identical except `output_config.effort`; same model throughout. Complete every sample request at one setting before starting the next, in a stable order, so cache reads are comparable across settings - and if the cache meters still differ materially between settings, say so and weight the read toward output-side cost.
  - Include a hard case the user knows about: curves are flattest on easy tasks, and the hard tail is where higher effort earns its cost.
  - **Side-effect gate**: if replaying a sample request executes tools that mutate real state, point the replay at a scratch environment or stub those tools first; a sweep is never worth a production mutation. If that isn't possible, sweep only the requests that are safe to replay and say so.
  - Read the curve as flat (the lower setting does this workload's work), steep (the higher setting is earning its cost - now a measured number rather than a fear), or mixed (name which tasks flipped - those are the candidates for the re-run-failures and per-user-turn effort levers below). Differences of a task or two of pass rate, or cents of mean cost, are within noise on single runs; the remedy is repeat trials at the settings in contention, offered with their cost.
  - The curve is per-workload *and* per-model. Keep the sample and the outcome check where the report says they live, and re-sweep after a model migration, a major prompt change, or a workload shift. Default effort differs by model, and the token allocation behind each level can change between models, so after a migration run a fresh sweep from the new model's own default (SKILL.md -> Thinking & Effort) rather than carrying a level over.

  What to expect by workload shape:
  - Research and knowledge work: nearly flat curves - in Anthropic's runs `low` gave up a few points for a third to a half off cost per task, `medium` matched `high`'s accuracy for noticeably less, and `high` bought nothing measurable over `medium`. Lower effort is also faster.
  - Long-horizon coding: a real tradeoff - each step down gave up a few points of pass rate (single digits in the published runs) for a substantially lower cost per task, and the highest settings bought little for a large multiple of the cost.
  - Hard work does not automatically need high effort: on one deep-research benchmark the published scores were nearly level across `low`, `medium`, and `high` while cost per task climbed. Only the sweep says whether more effort still buys accuracy on this workload.
  - Current curves per model: the Cost Optimization URL in `shared/live-sources.md`.
- **Re-run failures at higher effort** - when the workload has a usable failure signal (tests, a checker, a validator). Run everything at a low setting and re-run only the failures at a higher one: in Anthropic's coding runs this held the pass rate of running everything at the higher setting, or slightly beat it, for a little over half the cost, counting the failed cheap attempts. Use this for the saving, not the lift, and price in the checker and the doubled wall-clock on failures.
- **Vary effort between user turns** when the sweep's curve is mixed: run routine user turns at the lower setting and raise effort only for the ones that need it. Use the per-message form, which keeps the cached prefix (where it's accepted, when a change takes effect and how long it holds: the **Per-message Effort** URL in `shared/live-sources.md`). Something has to decide which turns are hard: the task type where the application knows it, or a classifier, whose own cost and mistakes count. Validate it on the eval like any other tradeoff.
- **Tell the model that time matters, and show it the elapsed time**, when wall-clock time matters: the published runs finished sooner and cost less per task for a small score cost. Append the clock as a new message after the newest user message (a mid-conversation system message where the model accepts one), never by rewriting `system` - recipe and figures: the Cost Optimization URL in `shared/live-sources.md`. Validate it like any other tradeoff.
- **Task budgets** (the model sees the budget and paces itself - this is the budget control that saves money): start from the 99th percentile of per-task token spend without a budget, then test up or down. The budget is advisory - it steers the model rather than stopping it - so verify adherence on the workload. Measured on coding: pass rate fell a few points as the budget tightened while cost per task fell by a much larger share - budgets bought efficiency at a price in pass rate that grows as they tighten. Budgets below the documented floor are rejected; very tight budgets can produce refusal-like behavior; set the budget once on the first request - a mid-task change invalidates the cache. Check model availability before wiring it in (beta, and not available on every current model) - parameter shape, the streaming requirement, and supported models are in this skill's SKILL.md -> Task Budgets (Quick Reference) and `shared/model-migration.md` -> Task Budgets.
- **Backstops that don't save per-task money but cap the damage**: a Managed Agents session budget is a hard dollar stop; a workspace spend limit is the final backstop on the whole workspace. On the Default Workspace it can miss some usage, such as Managed Agents sessions; the organization's spend limit covers that usage.

### 2.7 Model selection - last, deliberately

Model choice constrains the intelligence ceiling, which is why it comes after every lever that doesn't. (The exception is when the project has an eval and you are running the hillclimb loop: there `shared/evals/cost-hillclimb.md` walks model x effort early, because an eval can detect the case where a stronger model at lower effort is the cheaper cell. Without an eval that case is invisible and a model swap stays the riskiest change - keep it last.)

- **Check for an upgrade before a step-down.** If the workload runs a model a generation or two behind the current one in its tier, the cheapest lever can be the model string: in the published runs the cheapest upgrade was often the new model at a lower effort setting. That direction is not guaranteed - on a coding benchmark Claude Fable 5.2 at its default effort cost more per solved task than Claude Fable 5.1, and on one research benchmark it cost less per task but scored lower - so measure it on this workload before assuming it saves. It is still a migration - run the `migrate` subcommand for the breaking changes, re-run the prompt audit (§ 2.2), and re-sweep effort from the new model's default.
- **Price candidates in cost per completed task on your own traffic**, including the larger model at reduced effort - per-token price lists do not predict the ranking. In Anthropic's runs on one coding subset, a model with twice the token prices of the tier below it, run at `low` effort, matched that lower model at its default effort for about 7% more per solved task. Claude Fable 5.1 and the model one tier below it both largely saturate that subset, so the lower model at its default effort matched Claude Fable 5.1 for a fraction of the cost. Which model to start from is not this guide's call: take the current starting-point recommendation and per-task comparisons from the Cost Optimization URL in `shared/live-sources.md`, and current rates from the Pricing URL there. At the other end, the smallest model answered knowledge questions at a fraction of the cost per question of the model one tier below Claude Fable 5.1, with markedly lower accuracy - it fits high-volume work with checkable outputs, not long agentic loops.
- **Price the tail, not the median.** Compare models on the hardest tenth of the workload: on the typical task every model looks similar and the cheapest looks best, but the bill is decided by the tasks the cheap model fails - and the tail is where the money goes even when nothing fails (on one 20-problem research run, two problems carried 43% of the spend).
- **The stepping-down method**: sweep effort on the current model first; if `low` passes the eval, drop one model tier, **confirm which parameters and effort levels the target tier supports** (SKILL.md -> Thinking & Effort) - including the `thinking` configuration the current code sends, which the target may reject - reset effort to that tier's default - not a hardcoded level; the default and the supported range vary by model - and re-sweep down from there (on a tier without `effort` support, evaluate at its single default only). One notch at a time, against the eval - and when there is no cheaper tier, the lever is exhausted; say so rather than inventing a step. Current model lineup and discovery: `shared/models.md`; for model-swap mechanics and per-target breaking changes, the `migrate` subcommand (`shared/model-migration.md`). Switch between conversations, not inside one: a mid-conversation switch cold-starts the cache and, where the new model cannot read the old one's thinking blocks, runs on without that reasoning (`shared/preserved-thinking-migration/causes.md` § Switching models mid-conversation).
- **Two models can beat one, in exactly two measured shapes** - both are architecture changes; validate like one, and any design that routes a single conversation between models inherits the model-switch costs above:
  - **Advisor** (a cheaper executor runs the loop and consults a frontier model on hard decisions): pays when the capability gap between the two models is wide and the executor actually consults. The consult rate is the fragile variable - lowering effort can drop a pairing from consulting on most tasks to almost none, and then it scores below the executor alone - and gating the consult well requires a cheap signal; asking the executor to recognize the hard cases itself demands the very judgment it's missing. Benchmark first: on Anthropic's coding benchmark the flagship pairing landed about on the executor model's own effort curve - the advisor bought roughly what more effort did - so sweep effort and price the stronger model alone before adding the advisor.
  - **Orchestrator** (a frontier model plans and delegates bulk work to cheaper workers): buys something only when there is bulk to hand off - many independent pieces, ideally too many for one context window. On work larger than any context window it cost about half as much as the frontier model solo, for a lower score; on routine search work it paid as tail insurance (about half the average cost, less still at the expensive tail) but reversed on the harder full set. When the work is one dependent chain, or fits in a single context, the orchestrator pays for a plan, a handoff, and a merge that a single model gets for free - in every such case measured, the coordinator's model alone at lower effort came out ahead.

## Step 3: Apply, measure, keep or revert - one lever at a time

- Work down the ranked shortlist to decide which levers earn a diff - but **apply shortlisted levers in the § 2 order** (free wins -> effort/budgets -> model), not in savings-rank order: the ranking decides inclusion and where the eval budget goes; the § 2.x numbering decides sequence. Each lever that earns a place becomes **its own diff** (one lever per diff, so a revert is clean and effects attribute), applied and then measured: re-run the eval covering that lever's traffic class, and read pass rate and cost per task together against the previous kept configuration (the baseline for the first lever only). A lever that saves money and gives back accuracy is not an optimization - revert it and record why. A lever touching a path no eval covers cannot be validated by the eval you have: a free win there is measured on cost only, and said so; a tradeoff there stays an unapplied proposal (Step 0.2's marking rule).
- **Ask for the measurement budget once, not per run.** Present the validation plan with its total expected runs and cost - an effort sweep is several configurations at several trials each - and get it approved as a budget; within an approved budget, individual runs need no fresh approval. A shadow-run on live traffic roughly doubles production spend while it runs: it is its own approval.
- **Never keep or revert on a one-case swing.** Repeat trials within the approved budget until the decision clears the noise. The published bar - around fifty cases and at least five trials per configuration - is the standard for the production cutover; a smaller project eval is acceptable for per-lever decisions when trials are repeated. And validating a caching diff needs a warm cache: run the sample sequentially and measure from the second request on, or the 1.25x writes dominate and the free win reads as a regression.
- **When the user can provide no outcome check at all**: free wins become cost-only-measured diffs (or proposals, if no spend is approved), tradeoffs stay unapplied proposals carrying the published expectations, and offer a manual before/after spot-check of a handful of real answers - the user's review gates free wins, never a tradeoff. For an effort sweep specifically, a cost-only run is still worth offering: the same matrix with no pass-rate column, reporting per task the outputs at each setting laid side by side - exactly what the user needs in front of them to judge quality themselves. State plainly in the report which mode ran, and do not invent a grader to fill the gap. If the application doesn't log usage, adding `response.usage` logging is itself a free-win diff, and it is the measurement channel for everything after it without Step 1's reports.
- **Minimal eval recipe** - the cheapest thing that clears a tradeoff lever, so "needs an eval" is a next step rather than a dead end. Offer to build it with the user:
  - **Inputs**: a fixed set of ~20-30 real requests pulled from production logs or written by the user - enough for per-lever keep/revert decisions (the ~50-case bar above is for the final production cutover). Freeze them; every config runs the identical set.
  - **Judgment per output**: whichever is cheapest for the workload - golden answers to diff against, a short rubric the user scores each output on, or an automated checker (tests pass, JSON validates, required fields present). A model-graded judge is acceptable when nothing cheaper exists, but it is itself an approved API spend.
  - **Runner**: a script that runs the frozen inputs through one config, records each output plus `response.usage`, and reports pass rate and cost per task. Each config is one invocation; the sweep is a loop over configs.
  - **Cost and approval**: estimate it (inputs × configs × baseline cost per task) and get the user's go-ahead before running - this is real API spend under the standing approval rule.
- Keep-or-revert is decided locally, on the eval evidence. Shadow-run the winning configuration on live traffic before cutover, keep the eval running after it, and confirm the savings in the usage and cost reports **after** cutover - only where the traffic is attributable (Step 1's shared-key caveat applies to the confirmation read too). Read both sides of the comparison from the same API, with the same bucket width, both ends on bucket boundaries and `ending_at` at or before a `data_refreshed_at` you have already seen; for a same-day token comparison, a Console organization can read `usage_report/messages` with hourly buckets for both sides, but no legacy report has today's dollars: read those from `/analytics/cost` once its `data_refreshed_at` covers both sides (`shared/admin-api.md` -> Usage and Cost Analytics).
- Expect most levers not to fit any given workload. On the cookbook's worked example, most didn't earn a place - tool schemas too small for tool search, loops too short for editing or compaction, no numeric work for code execution - and the levers that came closest on cost each gave back a correct answer. The profile from Step 1 exists so optimization isn't blind.
- Plot configurations as score versus cost per task and take the Pareto frontier - that is what the cutover decision reads from.

## Workload shape -> lever

Adapted from the cookbook's takeaways table, for mapping a profile to levers (row 1's watch-out is extended):

| Where the cost is | Reach for | Skip it or watch out when |
|---|---|---|
| Same system prompt and tools re-billed on every call | Prompt caching with auto first, then an explicit breakpoint on the static prefix when many independent conversations share it or prefix layers change at different rates, and the 1-hour TTL or a keep-alive where gaps run past five minutes (§ 2.1) | Anything dynamic sits above the breakpoint - move that content into the user turn. And a cache that already reads well needs nothing: concurrent-batch misses (§ 2.5) aren't breakers, and a 1-hour TTL doesn't reach calls that are hours apart |
| Large reference document in every prompt | Move it behind a tool or skill | Each call needs most of the document rather than a section, or the eval shows misses on cases that hinge on rules the model has to go looking for |
| Many or heavy tool schemas | Tool search with `defer_loading` | Under roughly 10K schema tokens, where the search step is overhead |
| Images, PDFs, or large files in context | Downscale images to what the task needs, and use the Files API plus code execution for tables and PDFs | There is nothing to extract or compute so the sandbox only adds tokens |
| Unbounded user-supplied input | Token counting as an ingestion gate | |
| Bulky results piling up across a long loop | Context editing or compaction server-side; a client-side prune at natural boundaries, gated on models that run the preserved-thinking check (§ 2.3) | Loops are short or the cleared content is still needed, and note that every edit breaks the cache from that point - and a client-side edit of earlier turns also invalidates later thinking on models that run the preserved-thinking check |
| One self-contained step with bulky intermediates | Subagent, optionally on a cheaper model | The deciding model needs that intermediate context to judge well |
| Long visible responses | Specify the output shape with an example, with `max_tokens` as a backstop and a stop-sequence sentinel for early exits | |
| Thinking and tool calls dominate, and the eval has headroom | Lower `effort` first; check for a newer model in the tier (§ 2.7), then drop a model tier and re-sweep effort | Always a direct capability trade, so step down one notch at a time against the eval |
| Mostly routine cases with a few hard ones | Advisor tool on a cheaper driver | There is no cheap signal to gate the consult, leaving the driver to spot hard cases itself |
| No one is waiting on the response | Batch API, flattening a tool loop into one request by pre-fetching its inputs if you have to | A user is waiting, or when flattening changes how the model reasons |

## Step 4: Deliverables

1. **The cost profile and plan**: the Step 0 assumptions (scope, quality bar, baseline), the Step 1 token profile, and the levers chosen with the measured expectation each one carries - plus the levers deliberately skipped and why, so the next person doesn't re-litigate them. Label the shortlist table as ranked by savings ceiling, not application order, so it can't be misread as the diff sequence.
2. **The changes**: one diff per lever so effects attribute - applied and measured (expected versus measured cost per task, pass rate held or not) where the user approved the runs; left as proposals carrying their expected savings and published quality cost where they didn't, or where a tradeoff lever still needs an eval. When nothing cleared the ranking floor, this deliverable is "no changes recommended" - a successful outcome; say it plainly rather than manufacturing a lever.

**Report skeleton** (section order and required columns - keep the rest flexible):

- **Scope / quality bar / baseline / platform / pages fetched, with dates** (Step 0 assumptions)
- **Token profile** (Step 1)
- **Ranked shortlist** - table columns: `Lever | Type (free win / tradeoff) | Savings ceiling | Data source (measured / usage logs / code estimate)`. Ceiling is in the unit tier the data supports (Step 1 -> Rank the levers). Caption the table "ranked by savings ceiling, not application order."
- **Proposed changes** - one diff per lever, numbered in § 2 application order (free wins -> effort/budgets -> model), each tagged *applied and measured* / *proposed* / *needs an eval*
- **Levers skipped** and why (including any dropped for platform availability)
- **Next step / approvals needed** - measurement budget ask, eval prerequisite (name `/claude-api build-eval` for a fuller eval than Step 3's minimal recipe; with an eval, Step 3 measures this shortlist, or `/claude-api hillclimb` with the goal "Cut cost per request" runs its own search), or "no changes recommended"

## Sources and live references

The measured results above come from two published Anthropic sources (and the usage and cost report facts in Step 1 from a third); Step 0 requires the first and the Pricing page before anything is sized; the cookbook and the Usage and Cost Analytics API docs are fetched when the user needs the full write-ups or schemas:

- The platform guide **Optimizing for cost and intelligence** - fetch the Cost Optimization URL in `shared/live-sources.md`.
- The cookbook **Cost optimization on the Claude API** (`https://platform.claude.com/cookbook/cost-optimization-cost-optimization`) - a runnable end-to-end worked example of this workflow.
- The **Usage and Cost Analytics API** docs - the URL in `shared/live-sources.md`; the API reference pages linked from it carry the full parameter and response schemas.
- Per-model prices: always the **Pricing** URL in `shared/live-sources.md`, never remembered rates.
- The **Preserved thinking** page (URL in § 2.1) - required whenever the plan includes a lever that edits history, `system`, or `tools`.
