# HTTP Error Codes Reference

This file documents HTTP error codes returned by the Claude API, their common causes, and how to handle them. For language-specific error handling examples, see the `python/` or `typescript/` folders.

## Error Code Summary

| Code | Error Type              | Retryable | Common Cause                         |
| ---- | ----------------------- | --------- | ------------------------------------ |
| 400  | `invalid_request_error` | No        | Invalid request format or parameters |
| 401  | `authentication_error`  | No        | Invalid or missing API key           |
| 402  | `billing_error`         | No        | Billing or payment problem           |
| 403  | `permission_error`      | No        | Not allowed for this credential      |
| 404  | `not_found_error`       | No        | Unknown endpoint, or model not found or not available to your org |
| 413  | `request_too_large`     | No        | Request exceeds size limits          |
| 429  | `rate_limit_error`      | Yes, except a spend-cap 429 | Too many requests, or a monthly spend cap |
| 500  | `api_error`             | Yes       | Anthropic service issue              |
| 529  | `overloaded_error`      | Yes       | API is temporarily overloaded        |

## Detailed Error Information

### 400 Bad Request

**Causes:**

- Malformed JSON in request body
- Missing required parameters (`model`, `max_tokens`, `messages`)
- Invalid parameter types (e.g., string where integer expected)
- Empty messages array
- An `anthropic-beta` value that does not exist or is not enabled for your organization. Both cases return the same message: ``Unexpected value(s) `<value>` for the `anthropic-beta` header.``

**Example error:**

```json
{
  "type": "error",
  "error": {
    "type": "invalid_request_error",
    "message": "max_tokens: Field required"
  },
  "request_id": "req_011CSHoEeqs5C35K2UUqR7Fy"
}
```

**Fix:** Validate request structure before sending. Check that:

- `model` is a valid model ID
- `max_tokens` is a positive integer
- `messages` array is non-empty

---

### 401 Unauthorized

**Causes:**

- Missing `x-api-key` or `Authorization` header. With no credential, the Python and TypeScript SDKs fail before sending, so there is no 401 to catch
- Invalid API key format
- Revoked or deleted API key
- A proxy or gateway that reads only `X-Api-Key`: SDK and `ant` releases that send API version `2026-10-21` by default send the key as `Authorization: Bearer` (Microsoft Foundry clients don't). Change the gateway to read `Authorization`, or if you can't, see `shared/api-version-migration.md`, change 5
- OAuth bearer token sent via `x-api-key` instead of `Authorization: Bearer`
- Both `ANTHROPIC_API_KEY` and `ANTHROPIC_AUTH_TOKEN` set - the API key wins over the token (some older SDK majors send both headers), so a stale key fails even when the token is valid; unset the one you don't mean to use

**Fix:** Set `ANTHROPIC_API_KEY`, or run `ant auth login` and leave the client constructor empty. For raw HTTP with an OAuth token, use `Authorization: Bearer <token>` (not `x-api-key:`); if it still answers 401, see `shared/anthropic-cli.md`.

---

### 403 Forbidden

**Causes:**

- The credential's organization or workspace is not allowed to perform this operation.
- The request was blocked by an access requirement, such as a region restriction or identity verification, for a model your organization can otherwise use. The message says what to do.
- Rarely, the model server denies a request that passed the API's access check. The message is `Access to this model requires an access grant your request does not have.`

A model your organization cannot use is normally a 404, not a 403 (see below). A beta header your organization is not enabled for is a 400.

**Fix:** Check your organization's access and workspace settings in the Console.

---

### 404 Not Found

**Causes:**

- Typo in model ID (e.g., `claude-sonnet-4.6` instead of `claude-sonnet-4-6`)
- Using a retired model ID (see `shared/models.md`)
- A model ID that exists but is not available to your organization
- Invalid API endpoint

A model that does not exist and a model your organization cannot use return the same response, `not_found_error` with a message that starts with `model: <id>`. The API does not reveal whether a model exists to callers who cannot use it.

**Fix:** Use exact model IDs from the models documentation. You can use aliases (e.g., `claude-opus-5-6`). To see which models your organization can use, call `GET /v1/models`.

---

### 413 Request Too Large

**Causes:**

- Request body exceeds maximum size
- Image data too large

**Fix:** Reduce input size - truncate conversation history, compress/resize images, or split large documents into chunks.

Input over the model's context window is a different error: 400 `invalid_request_error` (`prompt is too long`).

---

### 400 Validation Errors

Some 400 errors are specifically related to parameter validation:

- `max_tokens` exceeds model's limit
- On API version `2023-06-01`: an invalid `temperature` value (must be 0.0-1.0)
- On API version `2026-10-21`: any `temperature`, `top_p` or `top_k` (every model), a `document` block directly in an `assistant` message, or a `text` block with non-empty `citations` in a `user` message - see `shared/api-version-migration.md`
- `budget_tokens` >= `max_tokens` in extended thinking
- Invalid tool definition schema

**Model-specific 400s on Claude Opus 5.6 / Claude Sonnet 5.6 / Claude Opus 5.5 / Claude Opus 5 / Fable 5/5.1/5.2 / Opus 4.8 / 4.7:**

- `temperature`, `top_p`, `top_k` are removed - sending any of them returns 400 (Claude Sonnet 5.6 can accept a default value before API version `2026-10-21`). Delete the parameter; see `shared/model-migration.md` -> Per-SDK Syntax Reference.
- `thinking: {type: "enabled", budget_tokens: N}` is removed - sending it returns 400. Use `thinking: {type: "adaptive"}` instead.
- **Claude Opus 5:** `thinking: {type: "disabled"}` returns 400 when `effort` is `xhigh` or `max` - it is accepted at `high` or below. Thinking is on by default, so omitting the param runs adaptive rather than disabling it.
- **Fable 5/5.1/5.2, Mythos 5/5.1/5.2:** an explicit `thinking: {type: "disabled"}` returns 400 at any effort (it is accepted on Opus 4.8/4.7). Omit the `thinking` param entirely instead.
- **Fable 5/5.1/5.2, Mythos 5/5.1/5.2:** if the organization or workspace is set to zero data retention (ZDR) - or any retention below the required 30 days - then **all** requests to these models return `400 invalid_request_error` ("In order to access this model, your organization or workspace must have data retention enabled."), even with a perfectly valid payload; ZDR only if expressly authorized by Anthropic. Check the retention configuration before debugging the request body.
- **Claude Opus 5.6:** the same 400, unless Anthropic has authorized the organization to use this model with ZDR. On a cloud platform, 30-day retention may need turning on. Claude Opus 5.5 and Claude Sonnet 5.6 have no such requirement.
- **Claude Opus 5.6 / Claude Sonnet 5.6:** the `thinking` and `computer_20251124` 400s in the next bullet apply (on Amazon Bedrock too), and `thinking: {type: "between_tools"}` is a 400 too. So is `speed: "fast"` (unless the Fast Mode page lists it for the platform), and so is a structured-output or strict-tool schema with a keyword that isn't part of JSON Schema, such as `nullable`. Output that never matches its schema is a 200 with `stop_reason: "schema_enforcement_failed"`, but a 400 on Amazon Bedrock (`shared/tool-use-concepts.md` -> When output doesn't match the schema).
- **Claude Opus 5.5:** `thinking: {type: "disabled"}` or `{type: "enabled", budget_tokens: N}` returns 400 `"thinking.type.disabled" is not supported for this model. ...` (`"thinking.type.enabled"` for the budget form) at every effort level - omit `thinking` and lower `output_config.effort` instead. On the Claude API, a `tools` entry of type `computer_20251124` returns 400 `'claude-opus-5-5' does not support tool types: computer_20251124.` followed by `Did you mean one of` and the accepted types - declare `{type: "computer_toolset_20260801"}` instead (no beta header, no `name` / display size). See `shared/model-migration.md` -> Migrating to Claude Opus 5.5.
- **Claude Haiku 5.5:** `thinking: {type: "enabled", budget_tokens: N}`, a non-default `temperature` / `top_p` (and any `top_k`; on API version `2026-10-21`, any value of any of the three), and an assistant prefill each return 400 (Claude Haiku 4.5 accepts `budget_tokens` and prefill on every API version, and the sampling parameters only on `2023-06-01`); a `fallbacks` list returns 400 (no server-side fallback); `thinking: {type: "disabled"}` returns 400 when `effort` is `xhigh` or `max` - it is accepted at `high` or below - and a per-message effort change with thinking off returns 400; on the Claude API and Google Cloud a `tools` entry of type `computer_20250124` returns 400 - send `computer_toolset_20260801`. See `shared/model-migration.md` -> Migrating to Claude Haiku 5.5.
- **Claude Fable 5.2 / Claude Mythos 5.2 / Claude Fable 5.1 / Claude Mythos 5.1 / Claude Opus 5.6 / Claude Opus 5.5 / Claude Sonnet 5.6 / Claude Sonnet 5.5:** `tool_choice: {type: "any"}` or `{type: "tool", name: ...}` returns 400 `tool_choice: type "tool" and "any" are not supported for this model.` - also on `count_tokens` and Batches. Use `{type: "auto"}` plus a prompt instruction (`strict: true` for schema-valid arguments), or structured outputs.
- **Claude Sonnet 5.5:** `thinking: {type: "disabled"}` returns 400 `To turn thinking off on this model, send "thinking": {"type": "between_tools"} instead of {"type": "disabled"}. The model does not think before responding. The short updates it writes between tool calls come back as thinking blocks.` - send `{type: "between_tools"}` to turn thinking off, or leave thinking on at a lower effort. `between_tools` has its own 400s: at effort `xhigh` / `max` (`output_config.effort 'xhigh' is not supported when thinking is disabled on this model. Use effort 'high' or below, or enable thinking.`), with `display`, `budget_tokens`, or `block_binding` beside it, on a per-message effort change (`messages.N: output_config.effort 'low' differs from the 'high' in effect before it; ...`), and on any other model (`"thinking.type.between_tools" is not supported for this model.`). On the Claude API and Google Cloud a `computer_20251124` tool returns 400 `'claude-sonnet-5-5' does not support tool types: computer_20251124.` - declare `{type: "computer_toolset_20260801"}` (Amazon Bedrock still accepts the earlier tool). An advisor tool `model` of Claude Opus 4.8, Claude Opus 4.7, Claude Opus 4.6, Claude Sonnet 5, or Sonnet 4.6 returns 400 with a Claude Sonnet 5.5 executor. The history-editing check in the next bullet also applies to Claude Sonnet 5.5 thinking blocks (with `prefix_mismatch_behavior` unset, a request that fails it might or might not get the 400), and `block_binding` is accepted only with thinking on. See `shared/model-migration.md` -> Migrating to Claude Sonnet 5.5.
- **Claude Fable 5.2 / Claude Mythos 5.2 / Claude Fable 5.1 / Claude Mythos 5.1 / Claude Opus 5.6 / Claude Sonnet 5.6 / Claude Opus 5.5 - preserved thinking / history-editing check (every account on Claude Fable 5.2, Claude Mythos 5.2, Claude Opus 5.6 and Claude Sonnet 5.6, and on Claude Mythos 5.1 on the Claude API, Vertex and Foundry; on the others, always when `prefix_mismatch_behavior` is `"error"`, and possibly when it is unset (on Bedrock and Vertex, that possible 400 applies to accounts and projects that first used Claude there on or after August 31, 2026; earlier ones might or might not get it)):** ``messages.N.content.M: Invalid `signature` in `thinking` block. The block is bound to a different conversation. Remove the block, or set `thinking.block_binding.prefix_mismatch_behavior` to "drop_block".`` (plus a sentence naming the beta header when it wasn't sent, and optionally one naming the first message that changed) means the system prompt, tool list, or an earlier message changed since that thinking block was produced. Account age doesn't rule this out, and the fix is the same work on every account. Retrying the same body never clears it; `count_tokens` can return the same 400. (In the Message Batches API the *unset* default drops the failing blocks or, on some models, can let them through, instead of failing the item - a Batches item fails as `errored` only with `prefix_mismatch_behavior: "error"` set.) Strip the named block and every thinking block after it (every thinking block, if the history holds `role: "system"` messages or two same-role messages in a row) and retry once, or resend with `thinking.block_binding.prefix_mismatch_behavior: "drop_block"` under beta `thinking-binding-controls-2026-08-01` (the beta is available on the Claude API, Claude Platform on AWS, Bedrock, and Vertex; Foundry unconfirmed - `shared/platform-availability.md`; without the header that field is a 400 ending `block_binding: Extra inputs are not permitted`); then fix the harness so it stops editing history (see `shared/model-migration.md` -> Migrating to Claude Fable 5.1 from Claude Fable 5). The same leading clause with *no* "bound to a different conversation" sentence is a tampered signature - always a 400, regardless of the setting.

**Common mistake with extended thinking on older models (Opus 4.6 and earlier):**

```
# Wrong: budget_tokens must be < max_tokens
thinking: budget_tokens=10000, max_tokens=1000  -> Error!

# Correct
thinking: budget_tokens=10000, max_tokens=16000
```

---

### 429 Rate Limited

**Causes:**

- Exceeded requests per minute (RPM)
- Exceeded input tokens per minute (ITPM) or output tokens per minute (OTPM)
- Reached the usage tier's monthly spend cap (no `retry-after` header, and retries fail until access resumes; on the Messages API, `error.details.error_code` is `enforced_spend_limit_reached`)
- On Claude Opus 5.6 and Claude Sonnet 5.6, used up the organization's share of time to compile JSON output schemas (error code `schema_compilation_rate_limit_exceeded`; a 529 on Amazon Bedrock and Vertex AI) - retry later, or send fewer different schemas. On those two platforms, and with HIPAA readiness or a customer-managed encryption key, it is more likely even with one schema, so send more slowly

**Headers to check:**

- `retry-after`: Seconds to wait before retrying
- `anthropic-ratelimit-*-limit`: Your limits
- `anthropic-ratelimit-*-remaining`: Remaining quota

**Fix:** The Anthropic SDKs automatically retry 429 and 5xx errors with exponential backoff (default: `max_retries=2`).

---

### 500 Internal Server Error

**Causes:**

- Temporary Anthropic service issue
- Bug in API processing

**Fix:** Retry with exponential backoff. If persistent, check [status.anthropic.com](https://status.anthropic.com).

---

### 529 Overloaded

**Causes:**

- High API demand
- Service capacity reached

**Fix:** Retry with exponential backoff. Consider using a different model (Haiku is often less loaded), spreading requests over time, or implementing request queuing.

---

## Common Mistakes and Fixes

| Mistake                         | Error            | Fix                                                     |
| ------------------------------- | ---------------- | ------------------------------------------------------- |
| `temperature`/`top_p`/`top_k` on Claude Opus 5.6 / Claude Sonnet 5.6 / Claude Opus 5.5 / Claude Opus 5 / Fable 5/5.1/5.2 / Opus 4.8 / 4.7 | 400 | Remove the parameter (see `shared/model-migration.md`)  |
| `budget_tokens` on Claude Opus 5.6 / Claude Sonnet 5.6 / Claude Opus 5.5 / Claude Opus 5 / Fable 5/5.1/5.2 / Opus 4.8 / 4.7 | 400  | Use `thinking: {type: "adaptive"}`                      |
| `thinking: {type: "disabled"}` on Fable 5/5.1/5.2 | 400    | Omit the `thinking` param entirely (accepted on Opus 4.8/4.7) |
| Org set to ZDR / retention below 30 days (Claude Opus 5.6 unless authorized, Fable 5/5.1/5.2, Mythos 5/5.1/5.2) | 400 on every request | The payload isn't the problem. Use a model without the requirement, such as `claude-opus-5-5`, unless the user chooses to turn retention on |
| `thinking: {type: "disabled"}` or `budget_tokens` on Claude Opus 5.6 / Claude Sonnet 5.6 / Claude Opus 5.5 | 400 `"thinking.type.disabled" is not supported for this model` | Omit `thinking`; control depth with `output_config.effort` (default `medium`) |
| `computer_20251124` tool on Claude Opus 5.6 / Claude Sonnet 5.6, or on Claude Opus 5.5 on the Claude API | 400 `does not support tool types: computer_20251124` | `{type: "computer_toolset_20260801"}` - no beta header, no `name` / display size; update the agent loop for member tool calls |
| `computer_20251124` tool on Claude Fable 5.2 / Claude Mythos 5.2, anywhere except Amazon Bedrock | 400 `does not support tool types: computer_20251124` | `{type: "computer_toolset_20260801"}` - no beta header, no `name` / display size; update the agent loop for member tool calls |
| `thinking: {type: "disabled"}` on Claude Sonnet 5.5 | 400 `To turn thinking off on this model, send "thinking": {"type": "between_tools"} ...` | `{type: "between_tools"}` at effort `high` or below (no other `thinking` field, no per-message effort change), or thinking on at a lower effort |
| `budget_tokens`, non-default sampling parameters, or assistant prefill on Claude Haiku 5.5 (code carried over from Haiku 4.5) | 400 | `thinking: {type: "adaptive"}` + `output_config.effort`; remove the sampling parameters; end `messages` with a user turn and use structured outputs |
| `thinking: {type: "between_tools"}` on any other model, or at `xhigh` / `max` | 400 | Send it only to Claude Sonnet 5.5 at effort `high` or below; otherwise omit `thinking` |
| `tool_choice` `any` / `tool` on Claude Fable 5.2 / Claude Mythos 5.2 / Claude Fable 5.1 / Claude Mythos 5.1 / Claude Opus 5.6 / Claude Opus 5.5 / Claude Sonnet 5.6 / Claude Sonnet 5.5 | 400 | `{type: "auto"}` + name the tool in the prompt (`strict: true` for schema-valid args), or structured outputs |
| Edited history replayed with thinking blocks (Claude Fable 5.2 / Claude Mythos 5.2 / Claude Opus 5.6 / Claude Sonnet 5.6 on every account; Claude Fable 5.1 / Claude Mythos 5.1 / Claude Opus 5.5 / Claude Sonnet 5.5 / Claude Haiku 5.5, preserved thinking) | 400 `Invalid signature in thinking block ... bound to a different conversation` | Stop editing history - keep the transcript append-only, using mid-conversation `role: "system"` / tool-change messages, turn-scoped `clear_at` reminders that are never deleted, server-side context editing, and summary-only compaction instead of edits; recover once by stripping the named block and every thinking block after it (every thinking block, if the history holds `role: "system"` messages or two same-role messages in a row; text and tool calls stay), or `prefix_mismatch_behavior: "drop_block"` (thinking on only - not with Claude Sonnet 5.5's `between_tools`) |
| `thinking.block_binding` without `thinking-binding-controls-2026-08-01` | 400 `block_binding: Extra inputs are not permitted` | Send the beta header where the controls beta is offered (`shared/platform-availability.md`); elsewhere remove `block_binding` and use strip-and-retry |
| `budget_tokens` >= `max_tokens` (older models) | 400 | Ensure `budget_tokens` < `max_tokens`                  |
| Typo in model ID                | 404              | Use valid model ID like `claude-opus-5-6`               |
| First message is `assistant`    | 400              | First message must be `user`                            |
| API key in code                 | 401 (leaked key) | Use environment variable                                |
| Custom retry needs              | 429/5xx          | SDK retries automatically; customize with `max_retries` |

## Typed Exceptions in SDKs

**Always use the SDK's typed exception classes** instead of checking error messages with string matching. Each HTTP status code maps to a specific exception class per SDK. For Rust, see `rust/claude-api/README.md` -> Error Handling.

### Exception class names by language

| HTTP | Python (`anthropic.*`) / TypeScript (`Anthropic.*`) | Ruby (`Anthropic::Errors::*`) | Java (`com.anthropic.errors.*`) | C# | PHP (`Anthropic\Core\Exceptions\*`) |
|---|---|---|---|---|---|
| 400 | `BadRequestError` | `BadRequestError` | `BadRequestException` | `AnthropicBadRequestException` | `BadRequestException` |
| 401 | `AuthenticationError` | `AuthenticationError` | `UnauthorizedException` | `AnthropicUnauthorizedException` | `AuthenticationException` |
| 403 | `PermissionDeniedError` | `PermissionDeniedError` | `PermissionDeniedException` | `AnthropicForbiddenException` | `PermissionDeniedException` |
| 404 | `NotFoundError` | `NotFoundError` | `NotFoundException` | `AnthropicNotFoundException` | `NotFoundException` |
| 422 | `UnprocessableEntityError` | `UnprocessableEntityError` | `UnprocessableEntityException` | `AnthropicUnprocessableEntityException` | `UnprocessableEntityException` |
| 429 | `RateLimitError` | `RateLimitError` | `RateLimitException` | `AnthropicRateLimitException` | `RateLimitException` |
| >=500 | `InternalServerError` | `InternalServerError` | `InternalServerException` | `Anthropic5xxException` | `InternalServerException` |
| net | `APIConnectionError` | `APIConnectionError` | `AnthropicIoException` | `AnthropicIOException` | `APIConnectionException` |
| base | `APIError` (both); `APIStatusError` (Python only) | `APIStatusError` / `APIError` | `AnthropicServiceException` | `AnthropicApiException` | `APIStatusException` / `APIException` |

The Ruby and PHP classes live in a dedicated errors namespace - write `Anthropic::Errors::RateLimitError` and `Anthropic\Core\Exceptions\RateLimitException` (not bare `Anthropic::RateLimitError`). All 4xx C# exceptions also inherit from `Anthropic4xxException`.

### Catch most-specific first, in a chain

Order `catch`/`except`/`rescue` clauses from the most specific subclass to the base class, with a separate clause for each category you handle differently - retryable (429, >=500, network) vs. non-retryable (4xx). The SDK defines a distinct class per status for exactly this reason; a single broad catch-all discards that information.

```python
try:
    msg = client.messages.create(...)
except anthropic.NotFoundError as e:          # 404 - e.g. bad model ID
    ...
except anthropic.RateLimitError as e:         # 429 - back off and retry
    ...
except anthropic.APIStatusError as e:         # any other non-2xx HTTP response
    print(e.status_code, e.message)
except anthropic.APIConnectionError as e:     # network failure before a response
    ...
```

The same chain shape applies in every SDK except Go and Rust: TypeScript `instanceof Anthropic.NotFoundError` -> `RateLimitError` -> `APIConnectionError` -> `APIError` (check `APIConnectionError` before `APIError` - in the TypeScript SDK it's a subclass of `APIError`, unlike Python where it's a sibling); Ruby `rescue Anthropic::Errors::NotFoundError` -> `...::RateLimitError` -> `...::APIStatusError`; Java `catch (NotFoundException) ... catch (RateLimitException) ... catch (AnthropicServiceException)`; C# `catch (AnthropicNotFoundException) ... catch (AnthropicRateLimitException) ... catch (AnthropicApiException)`; PHP `catch (NotFoundException) ... catch (RateLimitException) ... catch (APIStatusException)`.

### Go - `errors.As` then branch on status

The Go SDK returns a single `*anthropic.Error` for all non-2xx responses. Unwrap it with `errors.As`, then branch on `StatusCode`:

```go
_, err := client.Messages.New(ctx, params)
if err != nil {
    var apierr *anthropic.Error
    if errors.As(err, &apierr) {
        switch apierr.StatusCode {
        case 404:
            // bad model ID / resource
        case 429:
            // back off and retry
        default:
            // other API error - apierr.StatusCode, apierr.RequestID
        }
    } else {
        // transport-level error (*url.Error wrapping *net.OpError, etc.)
    }
}
```

### Error `.type` Field

All `APIStatusError` subclasses now expose a `.type` property (Python: `.type`, TypeScript: `.type`, Java: `.errorType()`, Go: `.Type()`, Ruby: `.type`, PHP: `.type`) that returns the API error type string (e.g., `"invalid_request_error"`, `"authentication_error"`, `"rate_limit_error"`, `"overloaded_error"`). Use this to classify errors by type name instead of by status code. `"billing_error"` is a 402 and `"permission_error"` is a 403.

```python
except anthropic.APIStatusError as e:
    if e.type == "rate_limit_error":
        # handle rate limiting
    elif e.type == "overloaded_error":
        # handle overload
```
