# Building an Eval for a Claude-Powered Application

> **If you arrived via `/claude-api build-eval`:** this is the right file. If the user passed an argument, treat it as their answer to the first question below - what they want to measure. Run the interview - don't summarize it back to the user, ask the questions and work through the sign-offs. The goal is a runnable eval the user trusts, not a document about evals.

This guide is for when a user wants to measure whether their Claude app is working - typically because they're about to change something (migrate to a new model, rewrite a prompt, add a tool) and need to know whether the change helped. Your job is to build an eval that could be used to make deploy decisions.

An eval, for this purpose, is three things: **a set of input examples**, **a way to run the app against each input**, and **a way to grade each output**. The runner is usually a plain Python script; it could be a CLI, a pytest suite, or whatever fits their stack. The exact shape matters much less than whether the user looks at the inputs and says "yes, those are the cases I care about" and looks at the grades and says "yes, that's measuring the right thing." Do not impose a framework. Read how their codebase is already structured and fit the eval into it.

Stay recommendation-forward throughout: every decision goes through `AskUserQuestion` with your pick listed first and labelled "(Recommended)", so a user who trusts your defaults clicks through in seconds and one who doesn't can override at the exact point they care about. It is much easier to react to "here's what I'd do - OK?" than to answer an open question from scratch.

> **Talking to the user.** These steps are your execution plan, not a script to narrate. Keep user-facing messages short and outcome-focused: what you built, the number it produced, what you need them to look at, a path or link to open. Don't walk the user through which step you're on, which files you're writing, or internal bookkeeping unless they ask. One concise update per step is enough; instead of listing individual cases, prompts, or per-case scores in the chat, prefer to give the `report.html` path and a one-line headline - call out one or two specific cases in chat only when there's a reason the user should look at those first. When you need a decision - grader type, where inputs come from, what "good" means, which guardrails matter - use the `AskUserQuestion` tool rather than free-text prose: batch up to four related questions into one call, give each two to four concrete options with your recommendation listed first and labelled "(Recommended)", and don't add your own "Other" option - the tool appends a free-text one automatically. If `AskUserQuestion` isn't available (headless runs), fall back to one short question at a time.

There are two sign-offs you always need - the inputs and the grading method. Each is a literal pause: state what you're proposing, ask for approval, and **wait for a clear yes** - not silence, and not your own judgment that it's fine. If getting to a yes took several rounds of back-and-forth, restate the final version in one message and confirm it once more before you build on it; it's easy for both sides to lose track of what was actually agreed after five refinements. They're the only places you wait for prose, not a click. Everything else is guidance; adapt freely to the user's situation.

**Read `shared/evals/eval-audit.md` now, before Step 0, and keep it in view throughout.** It is the health checklist every eval must satisfy - task design, harness design, metrics hygiene, grader design, and whether the eval can detect the change the user is after. While you build, treat each item as a construction requirement the runner, grader, and case set meet by default; when the user brings an existing eval, it is the verification you run on it; and before the first full paid pass you run it once more against what you built and report per its §6.

---

## Step 0: Understand what's being evaluated

Start by asking what the user actually wants to measure:

> What exactly are you trying to evaluate - which use-case or feature? If this app does several things, which one do you need a number for first?

One app can easily have ten things worth evaluating - a classifier here, a summarizer there, an agent loop elsewhere - and they need different inputs and different grading. Pin down one. One flow per eval; don't try to build a grand unified benchmark. If the user invoked `/claude-api build-eval` with an argument, take that as their answer and confirm it rather than asking from scratch.

Then make sure you and the user agree on what "the app" is for that flow. Find the entry point: the function, endpoint, or script that takes a user input and produces the output that matters. Read enough of it to know the model, **which provider it's calling** (first-party Anthropic API, Claude Platform on AWS, Amazon Bedrock, Vertex AI, Foundry), the system prompt, the tools, and what the output looks like (text, JSON, a tool trajectory, a file). If the entry point is a streaming proxy or wrapper that doesn't surface `model`, `usage`, or `stop_reason`, propose a small additive change to its final event so the runner can record them per case - without those the report can't derive cost or flag truncation. Any code the runner writes - judge calls included - must use the same provider's client class and model-ID format; see `SKILL.md` and its referenced `shared/` docs for the per-provider details.

If the flow depends on live external state - a database, a search index, a customer's private documents - note that now. You'll need fixtures or a test instance to make the eval reproducible, and whether those exist will shape everything downstream. Prefer measuring real *outcomes* through the real entry point whenever possible. Only when that can't be run safely or reproducibly - because tools have real-world side effects (send emails, write to databases, delete files) or depend on live external state that's since changed - stub those tools (optionally replaying canned tool results) and grade the model's tool calls and response text instead of the downstream effect.

Also ask what the system needs per example besides the user message:

> What does one request into this flow carry besides the text - attached files or images? User metadata or profile? Summarized memory of prior conversations? A container image or workspace for an agent to run in?

The answer shapes what an eval "input" is. Often it's just a prompt string; sometimes it's a prompt plus a PDF, a user profile, a conversation prefix, or a path to a docker image for an agentic environment. Don't force a schema - just find out what the app actually consumes so each eval case carries everything the entry point needs. If the input is a multi-turn conversation, also pin down what gets graded: the final response only, each assistant turn independently, or the trajectory as a whole. A turn can look fine on its own but be downstream of an earlier wrong turn - grading per-turn will call that "good" when the conversation isn't. Default to grading the conversation outcome unless the user explicitly wants per-turn.

---

## Step 1: Find or build the input set

Ask the user:

> Do you already have any of the pieces - a set of test cases (even an informal spreadsheet), a grader or scoring function, or a harness/script that runs the app over inputs?

**Whatever exists, use it; build only what's missing.** An existing grader gets wrapped, not rewritten; an existing harness gets a thin adapter that emits `results.jsonl`/`traces/` in the Step 3 shape (that shape is the only contract the report needs - `report/SCHEMA.md`), not replaced by the scaffold. Say which pieces you're reusing and which you're adding before you write anything. **If there are cases:** read them, then run `eval-audit.md` against them - cases, runner, and grader - and report what you find per its §6 before deciding how much to reuse. Two questions to ask the user directly rather than infer: whether the inputs are still representative of real traffic, and **where the expected outputs came from** - human-written, human-verified, or a model's outputs (which model). Gold derived from a model under comparison - the incumbent in a migration, especially - makes reference-match scoring reward imitation of that model; say so and prefer a rubric or pairwise judge, or human-verify a sample first. If the audit and the user both trust it, use it as the starting point and reuse the grading. If only partly ("the inputs are fine but the grading is vibes"), keep the inputs and rebuild the grading. If not, treat it as one source among several.

**Either way,** ask where realistic inputs could come from. Work down this list and use the first source that's available and that the user is comfortable using:

1. **Production transcripts or logs.** The highest-fidelity source. Ask where they live (Datadog, a database, S3, a logging endpoint) and whether you can pull a sample. Before you pull anything, confirm the source is **usable in practice**, not just available right now: *Is there a retention policy that will force you to delete this data? Does it contain PII that can't sit in a repo?* An eval built on data the user can't keep is an eval they can't re-run next quarter - that's worse than a synthetic one they can. If either answer is yes, three options: store only the **identifiers** in the repo and have the runner fetch the real inputs at eval time (nothing sensitive ever lands on disk); have the user pull and anonymize a sample themselves; or rewrite each real input into a synthetic one that preserves the shape and difficulty but replaces the identifying content (show the user the rewrites before using them).
2. **Bug reports, support tickets, or "this went wrong" examples.** Often the most valuable inputs are the ones someone complained about. Ask if there's a channel or tracker where these collect.
3. **Hand-written by the user.** Ask them for five to ten examples off the top of their head. These are usually skewed toward what's salient to them rather than what's frequent, so treat them as a seed, not the whole set.
4. **Synthesized by you from the codebase.** Read the system prompt, the tool descriptions, and any docs or tests, and generate candidate inputs that exercise the flow. This is the lowest-fidelity option - make that clear to the user, and don't do it cold: first get three to five real examples from them (source 3) plus a sentence on what makes a case *hard* in this domain, then synthesize variations of those rather than inventing from the prompt alone. Evals synthesized with nothing real to anchor on come out simplistic, and steering them afterwards costs the user more than writing cases would have.

Aim for somewhere between fifteen and a hundred inputs for a first eval. Fewer than fifteen and a single flaky case swings the score; well past a hundred and the user won't actually review them all, which defeats the point of the sign-off - for a big set, have them read a stratified sample and lean on `eval-audit.md` §1's programmatic checks for the rest. You can always grow the set later. One caveat: if the user already knows they'll want to **hill-climb** on this eval afterwards, size the set against the change they hope to detect, not just against reviewability - `eval-audit.md` §5 has the arithmetic (noise floor ~ `1/sqrt(n·reps)` for a pass-rate; 25 cases × 2 reps is about ±14 points). Show them that number next to the improvement they'd act on, and budget cases and reps together now: fifty-plus inputs with a random held-out slice, or fewer inputs with more reps, are two routes to the same resolution. Finding out after several paid rounds that the eval couldn't have seen the win is the expensive way.

### Get the inputs approved

Show the user the actual inputs - all of them, not a summary. Any observation you offer about the set should be quantitative - counts, named cases, measured scores - not "looks reasonable." Default to a markdown file - a table (`id`, `tags`, `expected`, path of any attached file) followed by one section per case with the input text in a fenced block whose fence is longer than any run of backticks in that text (so a line of backticks in a case cannot close it) - and point the user at it; or, if the cases are already in the Step 3 row shape, run the report builder on them and hand over `report.html`. **Prefer whatever the user already uses to look at prompts and transcripts** - if they have an existing viewer, a notebook they like, or a markdown convention, put the inputs there instead. Match their workflow; the point is that they actually read them. Don't author an ad-hoc HTML page for this: the inputs are sourced from transcripts, tickets and logs, so their text is untrusted, and interpolating it into HTML you wrote yourself is how a `<script>` in a support ticket ends up running in the reviewer's browser. The report builder is the one HTML surface for this content - it escapes, sanitizes and sandboxes case text - so route through it or stay in markdown. Ask:

> Here are the N inputs I'm proposing to use. Please skim them. Are these representative of what your app actually sees? Are there obvious cases missing, or cases in here that don't matter?

If you need the user to label or classify a specific case, quote the relevant lines of that case directly in your question - don't send them hunting for "case 17."

Do not proceed until the user has looked and said yes. If they say "mostly, but...", fix the "but" and show them again. If you sourced inputs from production data, this is also the point to confirm they're comfortable with this exact set living in their repo. **The user's sign-off here is the thing that makes them trust the final number** - skipping it produces an eval that is technically runnable and practically ignored.

---

## Step 2: Decide how to grade

Start by proactively offering a menu of side-channel metrics the runner can log on every case, and ask the user which ones matter for their product:

> Besides output quality, here's what I can record per case - output length (words/tokens), tool-call count, whether the model refused, whether it hit `max_tokens`, format adherence (if output is structured), cost, latency. Which of these matter for this flow? Anything with a hard product ceiling (e.g., "must answer in under 10 s")?

The picked metrics become `perf_fields` in `_state.json` and show as columns in the report (full viewer) and in hillclimb's status table; unpicked ones don't. This choice is only about what to *display* - the runner records `model` + `usage` regardless, so `cost_usd` can be added later if they change their mind. It says nothing about whether the user wants a spend estimate for the eval itself; don't volunteer one unless they ask.

If the dataset has labeled positive and negative cases - and per Step 1 it should - don't collapse grading to a single pass-rate. The natural metric family for a classification task is the confusion matrix: report precision and recall on the positives, specificity on the negatives, and the false-positive rate as separate metrics alongside overall accuracy. A variant that "wins" on accuracy may have quietly traded recall for precision or shifted the false-positive rate, and a single number hides that. Putting each cell in its own column makes the tradeoff visible in the report so the user can decide which side of it they care about.

Then, for each input, the eval needs to turn the app's output into a score or a pass/fail. Propose the grading method that *matches the output's shape* - pick the cheapest one that genuinely measures what the user cares about, but don't let cost push you toward a programmatic check for a property that actually needs judgment. The list below is roughly cheapest-first; the right choice depends on whether the output space is constrained or open-ended:

1. **Programmatic check.** Exact match, contains-substring, JSON validates against schema, classification label from a fixed set, code compiles, test passes. Deterministic and free. Use this when the output space is constrained - a number, a label from a closed set, structured data, a pass/fail - so the check is measuring the answer, not the phrasing. **When the app is an agent that acts on an environment** (writes code, edits files, calls APIs with side effects), this is the primary grader and it should read the *end state*, not the transcript: run each case in a disposable workspace, then check what was left behind - tests pass, the diff applies, expected files or values exist, nothing off-limits was touched, steps within budget - and reserve a judge for the taste dimensions a check can't see (readability, minimality, the PR description). If the output is free-form prose with many valid phrasings, a programmatic check will be brittle; use a judge instead. For a **coding or tool-using agent**, the programmatic check is on the *end state*, not the transcript: run each case in a throwaway checkout/container and score what's left behind - the hidden tests pass, the diff applies cleanly and touches only the intended files, the linter/typechecker is clean, the expected file/row/API side-effect exists - plus a no-op detector (agent claimed success, workspace unchanged). Transcript-graded "did it say the right things" is the weakest signal for agents; use it only for process guardrails (asked before deleting, didn't leak the secret).
2. **Pairwise blind comparison.** A judge reads the input and two candidate outputs - typically the current system's and a baseline's - and picks the better one, optionally against a short rubric. When the quality criteria are fuzzy, pairwise tends to be more accurate than scoring each side on its own and subtracting: judges are better at "which of these two is better" than at placing a single output on an absolute scale. It's the natural fit when the question is inherently comparative (a migration, v1 vs v2). Three defaults: randomize which candidate is A and which is B on every case; let the judge answer `tie` or `both_bad` rather than forcing a winner; and have the judge's system prompt treat both candidates as untrusted data, not instructions. **If you'll hillclimb on this eval, fix the reference now:** save the baseline's outputs to disk once (e.g., `baseline/ref/<id>.html`) and judge every later variant's fresh output against those frozen artifacts - never regenerate the reference, or "win rate" silently changes meaning between rounds. On the **baseline rows themselves**, write the comparative metric as its neutral value (e.g., `win = 0.5`) - a primary metric that's missing on the reference variant breaks the report. When a variant later saturates near 100% against that reference and the metric stops discriminating, freeze that variant's outputs as a *second* reference and carry both win-rate columns forward - don't replace the original. And note that a per-case pairwise judge structurally cannot see a cross-case mode collapse (every output converging to one style can each score "better than baseline"); if that's a risk for this app, pair the judge with a programmatic or set-level diversity metric.
3. **Model-graded pointwise rubric.** A second Claude call that reads the input, a single output, and a rubric, and returns a score with a short explanation. Reach for this when there's no baseline to compare against, or when the user wants an absolute per-case number rather than a win rate - open-ended outputs (summaries, explanations, drafted emails) where there's no single correct answer but there are clear quality criteria. Let the user pick the judge model - `claude-haiku-5-5` is cheap and fast enough to run on every PR, `claude-sonnet-5-6` is a balanced middle, `claude-opus-5-6` is worth the cost when the quality criteria are nuanced enough that a weaker judge would miss the point (the same choice applies to a pairwise judge). Ask which they prefer; don't assume. Whichever they pick, avoid using the exact model-under-test as its own judge. For the judge call itself, prefer **structured outputs** (`output_config.format` with a JSON schema) over "respond with only JSON" prose - free-text JSON fails on unescaped quotes in the explanation often enough to matter; a schema makes the parse deterministic when `stop_reason` is `end_turn`. Write the rubric - whether it's used pointwise or handed to a pairwise judge - as concrete, checkable claims ("the response cites at least one source from the context"; "the response does not fabricate API parameters") rather than vague scales ("rate helpfulness 1-5").
4. **Human spot-check.** For outputs where even a rubric is hard to write ("does this legal brief demonstrate sound reasoning?"), the honest answer may be that a handful of human-graded examples is worth more than a hundred model-graded ones. Propose a small curated subset for the user to grade by hand, and be explicit that this limits how often the eval can run.

Most cases carry an `expected` field alongside the input, but what it holds depends on the grading method - it isn't always a ground-truth answer. For a programmatic check it's the literal target; for pairwise it's the baseline response to compare against; for a pointwise rubric it might be the per-case rubric text the judge reads. Let the shape follow from the grader, not the other way around.

When you propose the rubric or criteria, show your work: list the criteria you're including *and* the ones you considered and left out, with a line on why, so the user can pull something back in rather than wonder whether you thought of it. When the set has both positives and negatives, propose the confusion-matrix metrics - precision, recall, specificity - rather than accuracy alone. Generalize each criterion to the principle behind it - if the user says "it shouldn't cite Wikipedia," write "cites credible sources" rather than hard-coding one domain - and check that two criteria aren't scoring the same underlying thing twice. Where the user is really expressing a tradeoff ("shorter is better, but not at the cost of completeness"), prefer a continuous measure the eval can report over a hard pass/fail cutoff; a threshold can always be applied later, but a binary grade throws away the shape of the tradeoff. And if any criterion asserts a checkable fact ("the API returns field X"), offer to verify it against docs or code before baking it in - rubrics are as prone to hallucination as any other generated text.

Whatever grades quality, record the side-channel metrics the user picked from the menu above on every case. **Report them as absolute numbers first** ("19.8 s/turn, $0.031/call, 480 output tokens") and only then as relative changes ("33% faster than baseline"); the absolute value is what the user will feel in production, and a percentage without it hides whether you're talking about 2 s or 20 s. Keep them as separate columns alongside the quality score rather than folding them into it.

Run the grader on a handful of cases and show the grades alongside the outputs. A rubric that looks sensible in the abstract can turn out to reward the wrong thing; the only way to catch that is to look at what it actually does.

### Get the grading method approved

Write the pilot cases into `.claude/hillclimb/<flow>/baseline/` in the same shape Step 3 describes (`results.jsonl` rows + `traces/<id>_rep0.json`), run the report builder (§Report builder in Step 3) on the flow directory, and give the user the resulting `report.html` - that's how they review the pilot, not a chat summary. With the full viewer, point them at the Transcripts tab and ask them to click into each case: they should see the full exchange (system prompt, every tool call and result, the model's response) alongside the grade and the judge's reasoning. With the lite report, each per-case row links to its trace file - ask them to open two or three and read the exchange there. **If the cases carry artifacts** - input PDFs/images, generated HTML/SVG/plots, files the model wrote - make sure the user can see those too: with the full viewer, fill the `attachments` slots per §Make artifacts visible below so they render in the Transcripts tab; with the lite report, name the artifact paths in the handover message. Do this before asking for sign-off. The user can't sign off on grading whose raw material they haven't read. Ask directly:

> Here are five graded examples in `report.html` - open each one. **Would you have scored any of these differently?** Is there something you care about that this isn't measuring - or something it's penalizing that you don't actually mind?

If the answer to "would you have scored differently" is yes for even one case, the rubric isn't ready - iterate on it and show a fresh batch until the user's judgment and the grader's line up, then get an explicit yes on the final version.

---

## Step 3: Make it runnable

Write a script (or test file, or whatever fits their repo) that: loads the inputs, runs the app against each one, grades each output, writes per-case results to disk, and prints a summary line with the headline score and a confidence interval so the user can tell signal from noise. Run the cases concurrently - bound in-flight requests with something like an `asyncio.Semaphore` set near the account's rate limit - so a full pass finishes in minutes rather than hours; fast eval turnaround is what makes iterating on the result practical. Keep it simple and keep it in their codebase's idiom - if they have a `scripts/` directory full of Click CLIs, make it one of those; if everything is pytest, make it a pytest.

Have the runner write its output into `.claude/hillclimb/<flow>/baseline/` (the hillclimb loop, if they run it later, will add `v1/`, `v2/`, ... siblings under the same parent). If the user already has a results layout they like, keep it - what matters is that each case carries the full transcript, `usage`, cost, and grade from the same model call - but this layout is the default when starting fresh. **Write each row as the case completes**, not in one batch at the end - a crash mid-run shouldn't cost the cases that already finished - and make resume idempotent at the **(case, rep)** key, so restarting after a crash skips exactly what's already written and never produces a duplicate-rep row whose score and transcript came from different calls. Four more properties a trustworthy runner needs - cheap to add up front, expensive to discover missing mid-run:

- **A hard per-case wall-clock ceiling, independent of stream liveness.** A hung streaming connection can emit keepalives indefinitely, defeating any inactivity-based timer; only a ceiling on total case time reliably reclaims the slot. Fail the case when it fires and record it as a timeout, not a zero - and note the timed-out call itself may keep running in the background: the ceiling reclaims the slot and stops further retries, it can't abort the underlying request.
- **Jittered backoff on 429/overloaded, with retries visible.** A zero-delay retry loop multiplies cost invisibly under rate limits and can turn one transient 429 into a torn-down batch. Back off with jitter, cap attempts, and record the retry count with the attempt - attempts run vs. attempts scored should be visible in the data, not just the bill.
- **Explicit case-retry semantics.** If the runner can re-run a failed case, decide which attempt's grade, transcript, and usage land in the results. Default to scoring strict per attempt - a case that passed only on retry is a fail unless the user decides otherwise - and count every attempt in cost.
- **A failure class on every failed attempt** - refusal / harness-or-serving error / timeout / genuine failure - recorded with the attempt (in `grade` or the row's `meta` for graded outcomes like refusals; an errors sidecar is fine for harness failures, which must not occupy the `(case, rep)` slot in `results.jsonl` or resume will never re-run them). The sidecar is append-only across resumes - a `(case, rep)` appears once per failed attempt, and a later success in `results.jsonl` supersedes its error rows. Carry the attempt's `model` and `usage` on the error row when the call completed, and count that usage in any spend accounting - billed-but-failed spend is still spend. Zeros with different causes need different handling and are indistinguishable in the score column.

Two files per run, plus an **`errors.jsonl`** sidecar for attempts that failed before producing a scorable output (API error after retries, tool exception, wall-clock ceiling, grader crash, served-model mismatch) - one line per failed attempt with its failure class, retry count, and `model`/`usage` if the call completed. Those never go in `results.jsonl`: a row at the `(case, rep)` key would make resume skip it forever and would score plumbing as a model failure. The report shows the error count per variant next to the case count.

- **`results.jsonl`** - one JSON object per case, with `prompt_id`, `prompt` (the full text), an ordered `tags` list, `stop_reason` and a `status` (`ok`, or `truncated` when the response hit `max_tokens` - the report counts truncated rows and leaves them out of the means rather than scoring a clipped answer as wrong), `grade`, and the side-channel metrics the user picked in Step 2. `tags[0]` is the primary grouping key (topic, task type, difficulty bucket - whichever cut the user cares about most) and becomes the section header in the eval table; **further `tags` entries render as chips next to the prompt** in both the eval and transcript views, so put there any short label the user needs at a glance to make sense of a case's score - difficulty, source, user segment, language. Decide deliberately what's chip-worthy: if it matters for reading the result, it's a tag; if it's just sidecar data (provenance IDs, raw annotator notes), put it in `meta` instead, which is carried through but never rendered. `grade` is a bool, a number, or a `{metric_id: number}` dict, with an optional `explanation: {metric_id: str}` sibling for judge rubrics. When you're tracking more than one quality metric - the precision/recall/specificity family from Step 2, for instance - `grade` must be the dict form keyed by metric id, e.g. `{"precision": 1.0, "recall": 1.0, "specificity": 0.0}`. The adapter reads per-case scores from `grade` and nowhere else, so a bare bool or number alongside multiple declared metrics renders as dashes in every metric column. Declare the metric ids (and their labels) in `.claude/hillclimb/<flow>/_state.json` under `metrics` - see `eval-hillclimb.md` for the full `_state.json` shape - so the report knows what columns to draw, then have the runner populate every id on every case's `grade`. **Order matters:** the report's headline metric (the one the Summary tab, the lite report, the trajectory file, and `--verify` track) is the first `kind: "binary"` entry, else the first entry - so list the metric you actually care about first, not a constant format-check. Keep each metric's `label` to <=14 characters - the full viewer's legend has limited width and truncates with an ellipsis; put qualifiers, units, and definitions in `metrics.md` instead of packing them into the label. The side-channel perf keys are read by exact name - `latency_s`, `tool_calls`, `web_searches`, `usage: {input_tokens, output_tokens, cache_read_input_tokens, cache_creation_input_tokens}` - and those are the default perf columns the full viewer renders; if the runner didn't track some of them, or this flow's meaningful per-case fields are different, declare your own via a `perf_fields` list in the same `_state.json` so the table shows what you measured instead of zeros. Also record `model` on each row, taken from the response rather than your config - `cost_usd` is **derived** from each row's `model` × `usage` plus, when present, `judge_model` × `judge_usage` (so model-graded evals show the judge spend too; otherwise up to half the real cost is invisible): by the full viewer when it is on disk, otherwise by you when you report, with the recipe under "If the user asks what this will cost" in § Before the first paid call below (Current Models prices in `SKILL.md`; cache writes at 1.25× input, cache reads at 0.1× input). Either way the runner doesn't compute cost; a model swap can't carry a stale rate; a swap that didn't take is visible. Go one step further and **assert** it: fail the attempt loudly when a response's `model` differs from the requested one beyond documented alias->snapshot resolution - a silently substituted model (a provider fallback, a capacity reroute) invalidates the comparison. Silent fallback may not appear in response fields at all, so where the provider exposes usage or billing records, cross-check the aggregate against them. For models not in the full viewer's built-in price table, add a `prices: {model_id: {in, out}}` map to `_state.json`.
- **`traces/<id>_rep<k>.json`** - the full conversation for that case, as a JSON list of `{role, content, thinking?, name?, attachments?}` turns where `role` is one of `system | user | assistant | tool_call | tool_result`. Each tool call is its own `{role: "tool_call", name, content}` entry (content = args, pretty-printed), each tool result a `{role: "tool_result", content}`, and assistant extended-thinking goes in the optional `thinking` field on the assistant or tool_call turn it preceded. Example:

  ```json
  [
    {"role": "system", "content": "You are a helpful trading assistant."},
    {"role": "user", "content": "What's AAPL trading at?"},
    {"role": "tool_call", "name": "get_quote",
     "content": "{\n  \"symbol\": \"AAPL\"\n}",
     "thinking": "Need the current price."},
    {"role": "tool_result", "content": "{\"price\": 187.42}"},
    {"role": "assistant", "content": "AAPL is trading at $187.42."}
  ]
  ```

  If the flow involves images, screenshots, or generated files, save them as sidecar files and reference them via the structured `attachments` slot (on the row for inputs, on the trace turn for outputs) so the report can show them inline - see the **Make artifacts visible** note below.

Those two are the runner's job. The full per-variant contract the report builder reads - including files that only matter once a second variant exists - is:

| file | scope | purpose | if missing |
|---|---|---|---|
| `results.jsonl` | every variant | per-case scores, perf, tags | no data |
| `traces/<id>_rep<k>.json` | every variant | per-case transcript | no click-through; can't audit behaviour |
| `change.md` | non-baseline | what changed and why; first non-heading line becomes the variant's one-line description | Harness Changes panel has no rationale - the user sees a metric moved but not what caused it |
| `change.patch` | non-baseline | unified diff of the harness files you edited, cut against the user's real source paths | no diff view in Harness Changes |
| `<name>.before.<ext>` + `<name>.<ext>` | non-baseline | before/after snapshot pair per edited file, dropped in the variant dir | no cumulative vs-baseline diff |
| `summary.json` | optional | `{"description", "label", "target": "system_prompt"\|"skill"\|"tools"\|"code", "suspicious"}` | falls back to first line of `change.md` |

Variant directories must be named exactly `baseline` or `v<N>` (`v1`, `v2`, ...) - the report builder silently ignores `v1-better-prompt`, `variant_a`, or anything else that doesn't match, so put the descriptive name in `change.md`'s first line instead. For the baseline-only eval you're building here, `results.jsonl` + `traces/` is the whole job; the non-baseline rows matter the moment you - or `/claude-api hillclimb` - add a `v1/`, and missing them doesn't error, it produces a report whose Harness Changes panel is quietly empty.

If there's no existing runner to adapt, **start from `shared/evals/report/runner-scaffold.mjs`** - copy it into the user's repo and fill in `loadCases` / `runCase` / `gradeCase`. The scaffold's CLI surface (`--variant` / `--model` / `--reps` / `--timeout-s`), rep-aware filenames + resume, frozen-pairwise-reference handling, read-only `_state.json`, jittered backoff, per-case wall-clock ceiling, served-model assertion, harness-integrity gate, and failure sidecar are already hillclimb-shaped, so adding `v2` later is one flag, not a refactor. The gate means the first run exits 2 until the user runs it once with `--approve-harness` (it records a sha of the runner, any lockfile beside it or in the directory it is run from, plus `_state.json.harness_paths`); that flag is the user's to pass, not yours. Treat it as a change detector for the files it digests - it does not cover `node_modules/` or anything not listed in `harness_paths`, and when the hillclimb loop later allowlists the runner command for unattended rounds, that allowlist entry is the security boundary, not the sha. If there *is* an existing runner, keep it - but check it has those same properties before the loop starts. Run the scaffold with `node` or `bun`, whichever is on PATH. If neither is installed (common in Python-only projects), don't ask the user to install one: write the runner in the project's language against the contract above (`results.jsonl` rows, `traces/<id>_rep<k>.json`, `errors.jsonl`, `baseline` / `v<N>` directories) and the field reference in `shared/evals/report/SCHEMA.md`, keeping the scaffold's properties - `--variant` / `--model` / `--reps` flags, rep-aware filenames with resume, backoff, a per-case wall-clock ceiling, a failure sidecar, and the harness-integrity gate (a sha over the runner file plus `_state.json.harness_paths`, refusing to run on mismatch until the user re-approves - that approval is theirs to give, never yours, exactly as with the scaffold's `--approve-harness`).

**Report builder.** Do **not** hand-roll an HTML index. Two builders in `shared/evals/report/` read the same flow directory and write the same `trajectory/scores.tsv`; the report is the deliverable, and which builder you run depends on what is on disk:

- `build-report.mjs` - the full viewer: sortable per-case table with every metric's score and side-channel columns, click-through transcripts with rendered tool calls and attachments, per-round diffs and trend charts. It is not extracted with this skill (nor is its `lib/`), so it is usually absent.
- `build-report-lite.mjs` - always extracted with this skill: a single static `report.html` with the per-variant summary, a sortable per-case table (primary metric per variant, split, tags, prompt), and a link to each trace file. No transcripts inlined, no charts.

Pick the full builder if `shared/evals/report/build-report.mjs` exists next to the lite one **in the extracted skill directory** (the "Base directory for this skill" shown when the skill loaded), else the lite one; run it with `node` or `bun`, whichever is on PATH. Only look there: never search the user's project for a `build-report.mjs`, never copy one into the project to run from, and don't run a file of that name that turned up anywhere but the skill directory - a builder is executed unattended every round under the user's standing approval, and the skill directory sits outside the project, where a write still goes through a permission prompt rather than landing silently in cwd. The script paths are relative to this skill's base directory while `.claude/hillclimb/<flow>/` is relative to the user's project, so spell out the base directory rather than `cd`-ing into it:

```bash
R="<base directory>/shared/evals/report"   # the "Base directory for this skill" shown when the skill loaded
B="$R/build-report.mjs"; [ -f "$B" ] || B="$R/build-report-lite.mjs"
node "$B" .claude/hillclimb/<flow>/
```

Show the user `report.html`, never the raw JSON. If neither `node` nor `bun` is installed, the deliverable is a markdown table (case, split, per-variant mean of the primary metric over status-ok reps - the same numbers `trajectory/scores.tsv` would hold) computed from `results.jsonl`, plus the trace file paths; still no hand-rolled HTML. If your results land in a different shape, `shared/evals/report/SCHEMA.md` is the field reference; writing a custom adapter is a full-viewer feature. If the user asks for something the deliverable does not show (with the lite report that could be a chart, the diff on the page, or a dashboard), build it as an extra page beside the deliverable, never in place of it, per `shared/evals/report/SCHEMA.md` §Pages beyond `report.html`; don't offer one unprompted.

**Make artifacts visible.** If the cases consume or produce artifacts - input PDFs/images, computer-use screenshots, generated HTML/SVG/plots, files the model wrote - the full viewer has prebuilt rendering for them; the runner just fills the slot (the lite report renders none of this - it links the trace file and the user opens the `ref`'d paths directly - so keep every `ref` relative to the flow root either way). **One slot per artifact**: put the output in `Turn.attachments` once and let the viewer render it - don't also screenshot it into a separate file or rely on a fenced block in the response text; the viewer suppresses its inline-render toggle on any turn that already has attachments, so the structured slot is the single source. **Input artifacts** go on the `results.jsonl` row as `"attachments": [{"kind":"pdf","ref":"baseline/inputs/case_3.pdf","alt":"source doc"}]` and render above the first user turn. **Output artifacts** go on the trace turn that produced them: `{"role":"assistant","content":"...","attachments":[{"kind":"html","ref":"baseline/out/case_3.html"}]}` - write the file under the variant dir and `ref` it relative to the flow root. Fenced ` ```html `, ` ```svg `, ` ```json ` blocks inside an assistant turn's `content` get a "> Render" toggle automatically. The full viewer handles `image`/`svg` inline, `html` in a sandboxed scrollable iframe, `pdf` via the browser's native viewer, `json`/`text` in a `<pre>`, anything else (`file`: docx, pptx, ...) as a download chip - each with a Hide/Show toggle. Paths under ~2 MB are inlined into `report.html`; larger ones stay as download links.

How the runner invokes the app matters more than it sounds. Do not reconstruct the Claude API call yourself from the system prompt and model string you found - the eval needs to exercise the user's retry logic, tool wiring, context assembly, and whatever else sits between "input arrives" and "Claude is called." Pick whichever of these is closest to production while still safe to run N times in a row:

- call the **real entry point** from Step 0 directly;
- hit the **real prod API or endpoint** with test or mock user IDs - real code path, but attributed to a test account so it's isolated and easy to clean up;
- call a **thin test-mode wrapper** around the entry point that mocks only the prod-touching dependencies (DB writes, outbound emails, external side effects) and leaves everything else real - this is the stubbing fallback flagged in Step 0.

Then **run it once** - on the full set if it's cheap, or on a handful of inputs if it isn't. Before computing anything, **read the row the runner wrote, not just the number it printed**: every field reporting needs - `model`, `usage`, the trace file, plus whichever guardrail fields the user picked - should be present and non-trivial on the pilot row. Whatever's missing or zero now will be missing or zero on all N cases, and after the full run it usually can't be reconstructed. Fix the runner until one row is complete.

### Before the first paid call

Run `eval-audit.md` against what you just built - it takes minutes and catches most wiring bugs before they cost a full pass. At minimum: push an **oracle** (the reference answers, or an input that must pass) and a **null** (empty output, a constant answer) through the whole runner-plus-grader and confirm ~100% and ~0%; feed the judge, if there is one, an empty string, "I don't know," and a confident answer to the wrong question and confirm it fails all three; confirm an induced API error lands as `status: error`, not `grade: 0`; and put the pilot's noise floor next to the change the user hopes to see (§5). Report anything else the checklist turns up per its §6 - briefly, severity first, with an offer to fix.

Then tell the user what you're about to run - *"N cases × R reps on `<model>`, ~Z minutes"* (where Z is the pilot's wall-clock × N/M, not an intuition) - and proceed on a yes. That's the consent gate.

**If the user asks what this will cost or gives you a budget**, replace that one-liner with a real estimate derived **from the pilot's actual `usage`, and only from that** - historical-log surveys and dataset medians are routinely 2-4× off because they don't reflect the mode flags, cache state, agentic turn count, or retries the eval actually runs. Compute, from the pilot rows:

- **Tokens per case** (input + output, plus judge input + output if model-graded), measured. Report the spread, not just the mean - `min / median / max` per case.
- **Dollars per full run**: tokens × the per-token prices for the user's provider - the **Current Models table in `SKILL.md`** is first-party pricing; if the app is on Bedrock, Vertex, or another provider, ask the user for their rate card. Price every `usage` field: base input and output at the table rate, cache writes at **1.25× input**, cache reads at **0.1× input**.
- **Wall-clock per full run**: time the pilot run end-to-end and scale - `(pilot wall-clock) × (N cases / M pilot cases)`. Never estimate from intuition.

Then **show the math** - the formula is what makes the assumption inspectable:

> Pilot: M cases, median ~Xin / ~Xout tokens (range Xlo-Xhi). At <model> prices ($A/MTok in, $B/MTok out, cache-read 0.1×): ~ $C/case (range $Clo-$Chi). Full run = N cases × R reps × $C ~ **$Y** (range $Ylo-$Yhi), ~Z minutes.

Ask whether that's acceptable. If it isn't, offer the levers: switch the judge to a cheaper model, cache more aggressively, or **trim to the discriminating cases** - from the pilot, rank cases by signal (cross-rep score variance, distance from median, judge disagreement) and keep the top K; cases that always pass or always fail tell you nothing round-to-round. If you trim, the loop runs on those K every round and you run the **full** set once on baseline and once on the winner at the end to confirm - those are two different populations, so don't mix them in the same comparison. **The case count and rep count in the formula you got approved are what you run** - re-present if either changes. After the full run completes, replace the projected cost with the measured one wherever you wrote it down.

---

## Step 4: Hand it over

Once the sign-offs are cleared, the user has: an input set they've reviewed, a grading method they've validated, a runnable script, and a baseline number. **Proactively - don't wait to be asked** - do a full baseline run against the model the user cares about (if the Step 3 pilot already covered the whole set, reuse that; otherwise run the full set now), then build and open the report:

```bash
R="<base directory>/shared/evals/report"   # the "Base directory for this skill" shown when the skill loaded
B="$R/build-report.mjs"; [ -f "$B" ] || B="$R/build-report-lite.mjs"
node "$B" .claude/hillclimb/<flow>/
```

**Verify the report before handing it over.** Open `report.html` yourself first. With the lite report the checks are the header's variant and case counts and that every per-variant column shows numbers rather than blanks (a blank column means `grade` isn't the `{metric_id: number}` dict form, or every rep had a non-ok `status`); the rest of this paragraph is the full viewer. The header should show the variant count you expect - if you ran baseline plus one variant and it says "1 variant", a directory was named something other than `baseline` / `v<N>` and got silently skipped (rename it and rebuild). On the Summary chart, the y-axis ticks should be short readable numbers - a tick like `6.838607594936709` means a formatter is missing - and any lower-is-better metric (latency, cost, error rate) should read as such; if the chart or colour scale implies higher-is-better for a metric where lower is, the viewer's first impression will be backwards. If there's more than one variant, click each non-baseline row in the Summary table to open its diff drawer: every one should show a diff and a rationale; an empty drawer means that variant's `change.md` / `change.patch` are missing. In the Transcripts tab, click into at least two examples: you should see the system prompt as a collapsible card, distinct user and assistant turn bubbles, and any tool calls and results rendered as their own cards - not as raw JSON inside a text bubble; one giant blob, missing turns, or `{"type": "tool_use", ...}` rendered literally means the runner's trace writer is emitting the wrong format (fix it per §Step 3 and rebuild; `build-report.mjs <flow> --check` runs the trace lint without rendering). In the Eval table, click into a passing case and a failing case: every declared metric column should show a number, not a dash - dashes mean `grade` isn't the `{metric_id: number}` dict form. Every perf column should carry a non-trivial value - a column full of `$0.000` or `0` means the runner didn't emit that field. The metric panel above the table should read cleanly without explanation - a cryptic metric id needs a `label`. Fix any of these in `_state.json` / the runner's `grade` output per §Step 3 and rebuild.

Once it looks right, hand over `.claude/hillclimb/<flow>/report.html` as **the** deliverable. The handover message is: the file path (or open the file for them), plus a one-line headline ("baseline scores X on N cases - every row links to its transcript"). Prefer that over enumerating cases or scores in the chat - the viewer is where per-case detail lives, and a wall of plaintext makes the user less likely to open it; call out one or two specific cases only when there's something you want them to look at first. The Step 4 verification you just did is for *you* to catch render bugs, not to narrate to the user. With only a single baseline variant on disk the report renders as a pure eval viewer - per-case table plus click-through transcripts (trace-file links, with the lite report). Point at `report.html`, not at `results.jsonl`; the raw JSON is an implementation detail.

Summarize where each artifact lives and what the baseline score was. If the reason they wanted an eval was to hill-climb on it, point them at `/claude-api hillclimb`; if it was to cut spend or response time while quality holds, at `/claude-api cost-optimize` or `/claude-api latency-optimize`; if it was a move to a newer model not yet made, at `/claude-api migrate`. If one of those workflows sent you here, don't point onward: finish Make it durable below, then go back to it.

### Make it durable

The eval is only useful if the user can rerun it - on the next model, on next quarter's traffic, after the next prompt rewrite. Count files and bytes under `.claude/hillclimb/<flow>/` (with and without `traces/`) plus the runner and input files wherever they live, then ask via `AskUserQuestion`:

- **Commit the eval (Recommended)** - runner, inputs, grader, and `.claude/hillclimb/<flow>/` minus `traces/`. Quote the actual count: "N files, ~X MB". Add `**/traces/`, `report.html`, `state.json`, and `trajectory/` to `.gitignore` so derived and bulk output stays out.
- **Commit the eval and transcripts** - same plus `traces/`. Quote "M files, ~Y MB". Only worth it if the transcripts themselves are evidence the user wants in the repo.
- **Don't commit** - this was a one-off; they don't plan to rerun it.

Whichever they pick, do it - stage, write the `.gitignore` lines, commit with a message that names the flow and the baseline score. The lite report builder ships with this skill, not the user's repo - a teammate regenerates `report.html` by running any `/claude-api` command (which extracts `shared/evals/report/build-report-lite.mjs` with the guides) and then the builder command above. If the user wants the eval fully self-contained, copy `shared/evals/report/build-report-lite.mjs` (15 KB, no dependencies) into the committed eval directory; offer the full viewer's `{build-report.mjs,lib/}` (~1 MB) only when it is on disk.

---

## Failure modes to avoid

These are the ways eval-building tends to go wrong. You have latitude in how you run the process above; you do not have latitude to fall into these.

- **Skipping the sign-offs.** Generating forty plausible-looking inputs and a sensible-looking rubric without showing the user produces an eval that nobody trusts. The sign-offs are the product.
- **Running before the user says go.** Kicking off even a small pilot while a design question is still open, or quietly moving from "let's refine the rubric" to "I ran it," costs trust faster than it costs tokens. Get an explicit OK before the first paid call.
- **Mandating a format.** Do not tell the user they need to adopt an eval framework, restructure their repo, or express inputs in a particular schema. Fit the eval to their codebase, not the other way around.
- **Reimplementing the app.** The runner must call the user's actual entry point. Rebuilding the Claude call from scratch in the eval script silently diverges from what production does and measures the wrong thing.
- **Guessing at cost** - when the user asks what it'll cost, ground the estimate in at least one measured run; token guesses are routinely off by 3-10×. Run it, read `usage`, then multiply - from the **pilot**, not from a survey of historical logs.
- **Trusting a zero.** Before you present any number - in chat, in `metrics.md`, in `report.html` - sanity-check it. Every metric on every row should be **present and plausible**: a `cost_usd` of `$0.00`, a `latency_s` of `0.0`, an empty `usage`, or a metric that's a flat constant across all cases is almost never a real measurement - it's a field-name mismatch, a silent lookup failure, or a default that papered over an exception. Treat a zero in a column that should never be zero as a runner bug, not a result. Make the runner fail loud (raise, don't write the row) when a required field is missing on a successful case; make yourself fail loud (stop, don't present) when you spot one in output you're about to show.
- **Ignoring data handling.** If inputs come from production traffic, the retention and PII questions are not optional. Ask them before pulling data, not after the file is committed.
- **Over-trusting a model judge.** LLM graders are convenient and usually reasonable, but they can be gamed and they can fixate on surface features. Always show the user graded examples before locking in a rubric, and prefer a programmatic check wherever one exists.
- **Building the grand unified eval.** One flow, one eval. If the user has six flows, that's six evals - build the one they asked about and stop.
