# Cost-reduction search: how to structure it

Guidance for running an eval-driven search whose central goal is **reducing cost** (at
equal-or-better quality) for a Claude-powered app - typically during a migration from an
older model and prompt to a current one. This is the procedure the hillclimb loop
(`eval-hillclimb.md`) follows when the user's Step 1 goal is cost; it assumes there is an
eval to measure quality against. Without one, use `shared/cost-optimization.md` instead - 
the no-eval checklist (caching -> input trim -> agent-loop hygiene -> output -> batch -> effort ->
model last). The lever order differs on purpose: with an eval you can *detect* that a
stronger model at lower effort is the cheaper cell, so the model × effort walk comes early
here; without one, a model swap is the riskiest change and belongs last. Where this file states a number, it
reflects measured behavior on representative benchmark evals except where a
practitioner report is noted as such, stated so you can anticipate the shape of
results; always re-measure on the user's own eval.

## The search order

Work the levers in this order. Each position exists because running it later corrupts
or wastes the steps in between.

**Step 0 - Caching health: check first, re-verify after every lever change.**
Caching is configuration, not a search lever - its health gates the accuracy of every
cost measurement below, and its dominant failure mode is silent invalidation. Quick
health check: cache breakpoints are set; the cached prefix contains no dynamic content;
`cache_read_input_tokens` is nonzero in responses. Do not restate or re-derive caching
design here - follow the skill's prompt-caching guidance (shared/prompt-caching.md
in the shipped package; its load-bearing practices: re-verify cache health after
every change, not just at setup; know what a healthy cache loop looks like in the
usage fields; and when reads drop, hunt down the specific invalidator) - but
re-run this health check after EVERY model or effort decision below. Two scoping facts matter for every
step below: the cache is per-model, and on the Messages API the top-level effort shapes
the rendered prompt. A mid-conversation change of the top-level effort can invalidate
all or part of the cache (the **Effort Parameter** URL in `shared/live-sources.md`; a
raw-API probe on a current top-tier model re-billed the full prefix on 3 of 3 effort
switches and on none of 9 same-effort continuations). The per-message form keeps the
cache on the models and `thinking` settings that accept it (the **Per-message Effort**
URL). Reports from first-party product surfaces about keeping the cache do not transfer
to API customers, because the serving path differs: check any such claim with an
API-side probe. The upshot: a lever change silently converts a healthy cache into
a cost regression that looks like model behavior, so re-verify cache health after every
step of the model×effort walk (Step 2), not only at setup.

**Step 1 - Audit the existing prompt and request config.**
Dated prompt content and legacy request parameters corrupt every later comparison: in
the harder arm of a measured migration (a heavily dated, extended prompt), the model
upgrade alone moved accuracy barely at all while auditing the same prompt recovered
more than ten times the gap; the milder arm of the same migration (lightly planted
cruft) measured a ~2× gap, so the multiple scales with how dated the prompt is. A
planted legacy thinking configuration (a dated budget-tokens shape) turned out to be
rejected outright - field-level, on every current model, probe-verified - and had to
be re-authored before any comparison could run at all; the period-correct form that
does run everywhere inflates cost instead of crashing, which is worse, because nothing
forces you to notice it. Newer models follow
legacy scaffolding MORE literally, so a model swap judged under a dated prompt can
mis-rank models - and can even *add* cost. The audit is cheap, runs once, and de-noises
everything after it. Run `prompt-audit` (the procedure ships as
shared/prompt-audit.md), and check request parameters against the current API
surface (see the model-migration guide), before any measurement you intend to keep.

**Step 2 - Model × effort: walk the staircase, don't sweep the grid.**
The cheapest configuration is frequently a *stronger* model at *lower* effort: the
stronger model tends to spend fewer tokens on the same task (a measured direction,
not a fixed magnitude), so it can win on cost as well as score. That
configuration is invisible to any procedure that fixes the model at default effort and
then tunes effort - and a full factorial grid finds it only by paying for every cell,
most of them in the expensive corner. Treat model × effort as one surface and search
it with a *staircase walk*: lay the cells out with model tier on one axis and effort
on the other. Cost rises with effort within each row - across tiers the measured
cost bands can overlap (see the bottom-up exception below) - and quality rises
(weakly) along both axes, so the cells that clear a pre-registered quality floor
form an upper-right region, the cheapest acceptable cell sits near that region's
lower-left boundary, and a monotone
walk from the top-left corner traces that boundary in roughly (tiers + effort notches)
cells instead of (tiers × effort notches) - and the cells it skips are the expensive
corner. (On cheap evals the walk buys pre-registrable discipline more than dollars:
one measured program's full grid cost ~$20 all-in.) Scope note: the "stronger model at lower effort" pattern is measured at list
prices on ordinary-sized tasks and is benchmark-dependent - the walk verifies it on
the user's own eval rather than assuming it.

*Set up the grid.* Rows are model tiers ordered by capability; columns are effort
notches (low -> high). Two regularities make the walk work, and one of them is the
load-bearing assumption to name in the plan: within a row, cost rises with effort
(measured in every row of both programs behind this guide); and at fixed effort,
quality rises with tier (held in every measured pair - where it bends, the walk
mis-prunes, which is part of what the registered confirm exists to catch). Quality
along the *effort* axis is only weakly monotone - in one measured family the high
notch drew below low on single-run screens (a tie within the measured ~±6 noise
band, while costing 1.7× the tokens) - so the walk never leans on it. The frontier tier above the
default top row, where one exists, sits *outside* the grid as an extension: it has
repeatedly priced above the top row's medium cell (~7× the eventual winner in one
measured migration), so treat it as a quality probe, not a cost candidate - the
cost-plausibility screen below is the test that decides this per workload.

*Round-0 diagnostic (before the grid spends anything).* From the baseline repeats
already run for the noise bar, read two signals out of the transcripts: output-token
share and turns per task. The third signal - effort sensitivity - costs one or two
cheap cells on the *old* model at a different effort. Output-heavy, multi-turn, and
effort-sensitive -> expect the winner near the top rows' low cells and budget repeats
there. Input-heavy, single-shot, effort-flat -> the exception class, where per-token
price dominates; the entry cell is the same, but expect to step down quickly and
budget repeats for the bottom rows. The diagnostic sets where repeats get spent,
never where the walk enters.

*Cost-plausibility screen (what "cost-plausible" means).* Project each candidate
tier's low cell from billing texture at matched effort - the tier's token prices
times a low-effort texture, which the round-0 diagnostic already bought on the old
model; if only the baseline's own-effort texture exists, discount it by the measured
round-0 effort ratio before applying the bar. (This is rule 4's effort-matching
requirement applied at screen time: a profile at a different effort overstates a low
cell by roughly the effort ratio, and at the screen the overstatement lands on the
silent-exclusion side.) A tier moves out to the above-grid extension only when the
evidence is overdetermined: no projection within the documented error band brings
its low cell in under the next tier down's medium cell - a bare point estimate
cannot establish "can't"; measured projection errors have run ~2× optimistic and
2.8× pessimistic - AND no measured or reported token-economy evidence suggests the
tier closes that gap in this workload's regime (smarter tiers spend fewer tokens per task, but how much is regime- and
pair-dependent, and the measured economies so far are single-draw readings - treat
them as direction, not magnitude). The screen is one-sided by design: when in doubt the tier stays in
the grid, because the walk makes inclusion errors cheap (the entry probe is that
tier's cheapest cell, and a fail prunes a whole column) while exclusion errors are
silent (only the on-fail extension trigger can catch one). Record the screen's
verdict and its basis in the pre-registration.

*Enter at the highest cost-plausible new-generation tier at low effort.* Three
reasons. Only the top-left corner gives an unambiguous walk - a pass prunes in one
direction and a fail prunes in the other, while from the bottom-left corner a fail
leaves two uphill directions and no way to choose without probing both. The entry
probe is the top tier's cheapest cell, so it is budget-bounded. And it doubles as the
regime test: if the whole top row fails the floor, the eval sits at or above the
models' capability frontier - upgrading is a quality story, not a cost story; stop
searching for savings and say so. (One honest cost: the top row *before the first
pass* has no incumbent, so its rightward walk is cost-unbounded by construction.
That is the regime probe's price.)

*The walk.*

- **Pass at (tier k, effort e):** record the cell as the incumbent with cost c*, drop
  the rest of row k, and step *down* a tier - from here on, only into cells projected
  under c*. The row-drop needs no quality assumption at all: every cell rightward of
  a pass costs more than the pass, so it cannot beat the incumbent whether or not it
  clears the floor. That makes the rule robust to effort non-monotonicity.
- **Fail at (tier k, effort e):** presume every lower tier at effort e also fails
  (the tier-monotonicity assumption above) and step *right*. Once an incumbent
  exists, step only into cells projected under c*, and cap the rightward walk at one
  or two notches - quality in effort is too weakly monotone to chase further.
- **Overlap probes:** after a fail-then-pass on tier k, cells of tier k-1 projected
  under c* may still be probed. This overlap - the smaller model working hard against
  the smarter model barely trying - is the only place the walk branches.
- **Extension trigger (the one upward move):** if the top row's low cell fails and
  the row's passing cells price near the above-grid extension tier, probe the
  extension's low cell before stopping. This is also the only recovery path for a
  tier the screen wrongly excluded - project it effort-matched (rule 4).
- **Stop** when no unprobed cell projects under c* and the extension trigger is
  quiet. The incumbent is the answer.

In one sentence: enter at the highest cost-plausible new-generation tier at low
effort; step down on pass, right on fail; prune by incumbent cost; the frontier
tier's low cell is the on-fail extension above the grid, and the old model at low is
the round-0 diagnostic below it.

*Decision machinery the walk cannot run without.*

1. **The floor is pre-registered before round 1** - for example the baseline's best
   repeat, with the rationale stated - never the baseline mean read after the fact.
   In one measured migration the registered floor was set above the baseline mean
   precisely because a one-repeat score at or just under that mean is as likely
   below baseline as at it - such a read is not admissible evidence of parity.
2. **Promotion needs n >= 2 near the floor.** Any cell about to become the incumbent
   whose margin over the floor is inside the noise bar gets a second run before c*
   moves. The errors are asymmetric and the expensive one is the false *pass*: a
   lucky pass sets c* and prunes the true winner, a lower tier failing says nothing
   about whether the pass above it was real, and the final confirm catches the error
   only after the pruned cells are gone. (Measured: a winner that passed at 11 of 20
   at one repeat drew 6 of 20 later on the identical configuration.) A false fail
   just sends the walk one cell right - cheaper, and the next rule covers it.
3. **Fails inside the noise bar of the floor get re-tested** before the walk steps
   right on their account.
4. **Pruning is calibrated deferral, not deletion.** Project a cell's cost from
   billing texture - the tier's token prices times a measured token profile MATCHED
   TO THE CANDIDATE'S EFFORT (a low-effort candidate projects from a low-effort
   cell's banked texture; the incumbent's profile at a different effort overstates
   the candidate by roughly the effort ratio - a measured case read 2.8× too high on
   an incumbent-at-higher-effort basis, and the effort-matched projection reversed
   the verdict to cheaper-than-incumbent) - and never from priors alone: early
   projections in one measured program ran ~2× optimistic, and optimistic
   projections *under*-prune. A pruned cell is deferred; re-admit it if the
   projections recalibrate.

*What the walk looks like on real evals.* Replaying the two measured migrations
behind this guide: on the ordinary-workload eval the walk reaches the eventual winner
in two cells - the entry cell passes at low, and the tier below passes at low once
the prompt is clean (under the surviving cruft it failed there, and was rescued by
the Step 4 re-probe - see that step's caveat) - and then asks the one question the
actual program never did, the next tier further down; the frontier-tier cell that
program did run plays the declared quality-probe role below. On the frontier-hard eval the entry cell fails the floor, and the same
tier's medium cell passes - one point over the floor, inside the noise bar, which is
exactly the case rule 2 above exists for: it gets a second run before it promotes to
incumbent. (The confirm's later 11, 6, 11 spread on that identical configuration is
the demonstration - a one-point margin at one repeat can be a 6.) The walk then steps down to the
mid tier's low cell - a probe the actual program never fired (projected cheaper than
the cells it did) - and on a fail would step right into the mid tier's medium cell,
which the program did fire: it came in under the incumbent's cost and failed badly.
There the walk stops, pruning without running it the mid tier's high cell, which the
actual program paid real money to learn was priced above the incumbent. (That program's winner read -46% vs the same model's high setting and -43% vs the
old-model baseline on fresh-run means, where the single cheapest selection pass read
-50%/-48% on the same comparisons: report the fresh-run means, never the favorable
end of a spread. Both arms were costed from the eval harness's own token ledger; with
both arms re-priced the way the API bills cached tokens (exact token counts from the
cache breakpoints), the reductions run a few points smaller - ~-40% on the baseline
comparison - and the arms compare like-for-like either way.) The frontier-hard case is also the cautionary half: the winner's
pre-registered confirm FAILED its stability clause - the identical configuration drew
11 of 20 on the selection pass and then 11, 6, and 11 across the three fresh confirm
runs - so the honest verdict was "cost cut firm,
mean quality comparable within noise, NOISIER than baseline", and the headline had to
be the confirm's number, not the selection round's. Which regime you are in decides
whether upgrading is a cost lever or a quality lever; the entry cell is what tells
you, in one bounded probe.

*Per-cell honesty rules (they apply to every probe in the walk):*

- **Single-run reads are pass/fail evidence, not rankings.** A single eval pass can
  swing several points on sampling alone (a recorded small-set example: ~8 points,
  ±6 across repeats). The honest single-run signals are *telemetry* - realized
  thinking tokens, output tokens, and tool rounds per case - not small score deltas.
  Measure the noise bar BEFORE the walk (repeat runs of the incumbent config, or
  pass@k over existing results files), so the floor margin and the promotion rule
  have a number to work with.
- **Confirm the effort dial is alive before crediting a rightward step.** Effort
  curves are per-model-family and not always monotonic: measured cases include a
  family where medium beat high, and a score curve with a knee that endpoint
  sampling cannot see. If a step right does not change realized thinking tokens, the
  dial is dead for that family - further rightward cells are the same cell at a
  higher price, so treat the row as exhausted.
- **Walk cost readings are cache-cold.** Don't count on cells sharing cache - the cache is
  per-model and top-level effort shapes the rendered prompt (Step 0) - so production cost
  will be cheaper than walk cost by the cache rate; either warm each cell or
  annotate the readings. Keep effort fixed within any session whose cost is being
  measured, or cache invalidation noise lands in the effort arm's numbers.
- **State the billing basis per cell.** An eval harness's cost ledger can differ from
  what an API customer pays - a harness may count cache reads and writes differently
  from how the API bills them (exact token counts from the cache breakpoints) - and
  the same run can differ materially in reported cost across accountings. Check how
  the ledger prices cache reads and writes before quoting absolute costs; ratios
  between cells on the same basis are more robust than absolutes.

*Declare a quality probe, or the ceiling goes unmeasured.* By construction the walk
never fires the expensive corner, so a migration that passes early never learns what
the top tier at high effort would have bought. If that number is wanted - it usually
is, once - run the top-right cell, or the above-grid frontier tier at low, as ONE
declared quality-reference cell outside the cost walk, marked as such in the plan.
Skippable on tight budgets.

*When entering from the bottom is defensible.* Two cases. (1) Steady-state tuning - 
already on a current-generation model with a tuned prompt, just trimming: sweep
effort downward from where you are, but ALWAYS add the single next-tier-up-at-low
probe. The blind spot it closes: a bottom-up sweep that finds quality fine and cost
high at a lower tier never escalates, so the cheaper-better cell one tier up at low
is never tested. The measured billing overlap is why this is unsafe to skip: in one
program the top tier's low cell drew per-run costs both below and above the mid
tier's medium cell across two draws (~0.8× and ~1.5× its cost, the mid cell itself
a single draw) while solving more cases in both - adjacent tiers' measured cost
bands overlap, so tier order cannot be trusted to give cost order
(overlap evidence for the hazard, not an observed firing of the blind spot itself:
in that program the mid tier's cell also failed the floor, so even a bottom-up sweep
would have escalated). (2) A total budget of a cell or two plus a round-0 diagnostic
reading "exception class": go straight to the same-tier successor at low and accept
the risk of missing the inversion.

(For what the effort knob is and when the top of the range earns its cost, see the
skill's effort-level guidance - a pending skill update, not yet in the shipped
package; this section is about how to SEARCH it.)

**Step 3 - Prompt-hillclimb on the frozen model.**
Prompt wins do not transfer across models - measured gains of +30 and +15 points on two
model families were each model-specific, and one newer model's failure mode was not
prompt-addressable at all. Hillclimbing the prompt before the model is frozen wastes
the climb. Run the loop per the hillclimb guide, with the cost-specific rules below.

Do not assume the prompt is where the cost lives. The Step 1 audit tells you what is
*wrong* with a prompt; only measurement tells you what the wrongness *costs*. In one
measured case a dated opener full of turn-inflating ritual (forced plan files,
re-read-after-every-edit, full test suite after every change) audited as an obvious
cost win - and the cleaned opener failed to save anything: both cleanup cells landed
above the CEILINGS of their pre-registered 80% cost intervals (the cleaned cell's
point prediction was a ~32% cut), and inside the incumbent's own identical-config cost
spread measured later (so "cost more" is within noise; "missed its pre-registered
cost interval entirely" is the solid finding). The engagement census (below) showed the
forced-reasoning ritual was fully ignored while a plan-file instruction was genuinely
obeyed in 17 of 20 runs - and deleting all of it saved nothing, because per-run cost
was bound by turn count and context growth, not by opener text. That is sharper than
"models ignore dead text": even the obeyed scaffolding was not where the cost lived.
Pre-register the falsifier before the cleanup round - "if the cleaned prompt does not
come in under a named cost bar, the prompt lever is exhausted here, say so" - so a
no-win closes the lever with a recorded finding instead of inviting another round of
edits at the same dead wall.

**Step 4 - After the prompt climb, re-probe one cell down-left.**
One effort notch lower, or one tier lower at the effort that just passed. Cleanup can
make a previously failing cheaper cell viable, so the walk's verdict on those cells
expires when the prompt changes: in one measured migration the mid tier's low cell
went from 0.64 under the dated prompt to 0.98 after the transcript-driven cleanup on
the frozen model. Honest caveat: that rescue came
from the round-3 transcript-driven cleanup; whether the lighter pre-grid mechanical
audit (Step 1) alone recovers such cells is untested - the earlier program's arc
suggests it recovers much of the gap (audited cells scored far above swap-only cells
on the same eval), but treat that as suggestive, not measured, for this specific
re-probe. One cell, not a re-opened search: if it passes under the incumbent's cost,
it becomes the configuration the confirm tests; if not, the incumbent stands.

**Step 5 - Final effort re-sample = the registered joint confirm.**
After the prompt climb (and the Step 4 re-probe, if it promoted a cheaper cell),
re-sample effort around the chosen point at n>=3 and make that
run the pre-registered confirm of the full (model, prompt, effort) configuration - the
three adoption gates below, registered before it fires, on held-out cases if any exist.
This is the number to report. (The prompt winner was selected at the earlier effort
point; the direct prompt×effort interaction is unmeasured, so a prompt tuned under rich
thinking may not hold at lower effort - the joint confirm is the insurance.)

**Step 6 - Multi-model topologies only behind a task-shape preflight - usually never.**
Across every measured comparison, one strong model at the right effort beat every team
shape on the cost-score plane: cheap tokens pay by *substitution* (the cheap model does
the work instead), never by *addition* (a helper alongside a strong lead) - a strong
lead pays roughly an order of magnitude in its own tokens to consume cheap help. The
bar for any topology candidate is the model×effort frontier from Step 2 ("does this
beat what the effort dial gives for free?"). Documented exceptions worth a preflight:
the executor is constrained to be cheap or non-Claude (then one up-front plan call by
the strong model, with zero mid-run interaction, can pay); the executor is genuinely
weak (advisors pay below the lead's tier, with a floor); or the task has a visible,
checkable artifact (verification transfers; capability does not).

## Adoption gates - register before round 1

A candidate change (prompt edit, effort cut, model swap) is adopted only if ALL three
pre-registered gates pass:

1. **Quality band** - held-out score within a named band of the incumbent (state the
   band before running).
2. **Cost margin** - strictly cheaper beyond a registered margin, measured at the
   stated pricing basis.
3. **Mechanism** - the *predicted* mechanism appears in the measurements (e.g. "this
   edit removes duplicate lookups" must show up as fewer tool calls, not just a lower
   bill). A cost tie with the right mechanism and a cost win with the wrong mechanism
   are both rejections: the first is an edit that didn't bite, the second is an
   unexplained confound that will not survive contact with production.

The final joint confirm (Step 5 of the search order) reports against these same gates;
three sequential selections, each made on the data that chose it, overstate the
combined win, so the confirm's number - not the per-round selection scores - is the
headline.

## Measurement discipline

- **Noise bar first.** Before round 1, answer "how big must a delta be to be believed?"
  with a number, from repeat runs of the unchanged config. The same baseline repeats
  feed the round-0 diagnostic of the model×effort walk (Step 2): read output-token
  share and turns per task out of their transcripts while measuring the bar. If the tuned artifact is
  itself a stochastic generation (e.g. a built index or wiki, not a fixed prompt),
  measure *build* variance with a no-change rebuild control before judging any edit.
- **Selection set != holdout.** The split whose score picks winners each round is a
  selection set, even if the guide calls it "test". Pre-register confirm runs for the
  headline and expect train->holdout shrinkage.
- **Pricing basis discipline.** Lock and state the pricing basis up front (which price
  sheet, whether cache-adjusted, promo vs standard). The same run's reported cost can
  diverge severalfold across bases - cached input bills at a tenth of the fresh-input
  price, so cache-adjusted and flat accountings of one run separate fast at high
  cache rates. Do paper arithmetic with the rate card before spending:
  it can exclude whole configurations with zero eval runs.
- **Register cost in the objective.** An optimizer optimizes exactly what is
  registered: a quality-only climb raised cost per deliverable by 75% in one measured
  search. If the goal is cost-subject-to-quality, the gates above ARE the objective - 
  write them into the plan sign-off.
- **One lever per round, frozen arm.** Move exactly one axis per round so wins and
  regressions are attributable.
- **Make the optimizer predict before it measures.** Require, in each round's
  proposal, a point estimate and an 80% interval for every cell - on score AND cost - 
  plus named falsifiers ("if X happens, the lever is dead; say so"). Compare outcomes
  to intervals after each round, and shift and widen the next round's intervals after
  misses. This turns every round into a correction of the optimizer's own predictions: in
  one measured search the optimizer's round-2 cells both landed just below its solved
  intervals; it said so, re-centered, and the falsifier it registered for round 3 is
  what caught the prompt-lever no-win cleanly.
- **Verify serving identity and wiring before believing any arm.** Record the model id
  from the *response*, not the config; confirm usage fields are present per case; run
  on an eval surface that reports them; disable any auto-retry scoring that passes on
  either attempt. A result without wiring receipts is not evidence.
- **Audit graders before believing persistent failures.** Re-grading has shrunk a
  claimed +9-point win to +3 in a measured case. When a case fails every round, suspect
  the grader before grinding prompt content at it.
- **Routers price only on the full traffic frame.** A difficulty-router evaluated on a
  hard subset self-defeats (everything routes to the big model and you pay the routing
  overhead for nothing); its savings exist only on the full distribution, and are
  paper-only until the predictor is tested.

## What drives prompt cost (measured mechanics)

- **Cost scales with extra actions triggered, not prompt length.** In one measured
  decomposition, a single extra tool round added roughly a third of the per-case
  cost, while longer-but-inert prompt text was nearly free - *when cached*.
- **Census engagement before trimming.** Before editing scaffold instructions, count
  in existing transcripts the artifacts each instruction demands (plan-file writes,
  forced reasoning blocks, capped or repeated reads, per-edit suite runs, narration
  phrases) - and subtract the prompt's own occurrences of each marker, or static text
  masquerades as engagement. Near-zero corrected counts mean the model is ignoring
  that text: dead weight, nearly free while cached, and deleting it will not cut cost.
  Expect mixed pictures - in the measured case the forced-reasoning ritual counted
  zero everywhere while a plan-file instruction was engaged in 17 of 20 runs. A
  two-cell ablation (cleaned opener vs cleaned-plus-ritual) is cheap and settles
  whether a suspect block is load-bearing: here the two cells landed within 2% on cost
  and tied exactly on the held quality gate (the partial-credit diagnostic moved, a
  reminder that "tied" is metric-relative) - the ritual was dead weight at the scale
  the test could detect.
- **The expensive patterns are action-triggering instructions.** "Verify twice"
  (+48% per-case cost via duplicate lookups and re-deliberation) and "be maximally
  thorough" (+39% via unneeded tool calls) together cost roughly twice as much as all
  other measured cost-adding patterns combined. Audit for instructions that trigger
  redundant actions before trimming words.
- **Charge a prompt edit its own token mass at the real cache-adjusted price.** A
  standing directive that rides every request must net positive against its own mass:
  one measured 650-character directive produced exactly the predicted behavior change
  and still only tied on cost, because its per-request mass canceled the saving.
- **Brevity caps save money through shorter replies** - a reply-quality tradeoff to
  surface to the user, not a free win. Flag the median reply-length change alongside
  the cost saving.
- **Output tokens are the latency lever too.** In latency-bound products, output-token
  prompting rises in priority: one customer self-reported ~11% output-token cuts with
  quality flat-or-up (a practitioner report, not a benchmark measurement), and streamed
  tokens are directly perceived latency.

## Stopping rules

- **Prompt rounds:** wins come in rounds 1-2; stop when two consecutive variants fail
  to beat the incumbent beyond the noise band; cap at ~3-4 rounds per model.
- **Effort:** savings saturate stepwise (each step down saves less while variance
  grows). Stop inside the noise band. Remember lowered effort doesn't fail fixed cases - 
  failures MOVE between runs ("shallower thinking fails wherever the margin is thin"),
  so effort-cut decisions need aggregate non-inferiority over multiple runs, never
  per-case reads.
- **The model×effort walk:** stops itself - when no unprobed cell projects under the
  incumbent's cost and the extension trigger is quiet, the incumbent is the answer.
  Do not keep probing "to be sure";
  the declared quality-reference cell is the sanctioned way to buy information
  outside the walk.
- **Overall:** when the joint confirm passes its gates, ship; when it fails, report the
  best gated configuration honestly rather than re-searching on the confirm data.
