# Eval health checklist

This file is loaded whenever an eval is being **built** (`build-eval.md`) or **climbed on** (`eval-hillclimb.md`). It has two jobs. When you are writing the eval, every item below is a construction requirement - the runner, grader, and case set you produce should satisfy it by default, not after someone flags it. When the user brings an existing eval, it is the verification pass you run before building anything on top of it. Either way, run it once more before the first full paid pass and before round 1 of a hillclimb.

Before trusting an eval to tell you which model, prompt, or configuration is better, check that the eval itself is sound. A broken eval produces confident-looking numbers that point in the wrong direction, and a hillclimb over a broken eval just multiplies the misdirection: you will "improve" an artifact and ship nothing. In practice the most surprising eval results usually turn out to be bugs in the eval rather than facts about the model, so an hour of auditing up front routinely saves days of chasing phantom differences.

The checks are grouped into **task design** (are the cases right?), **harness design** (is the scaffolding right?), **metrics hygiene** (are cost and latency measured correctly?), **grader design** (is the scoring right?), and **can it detect the change you're after** (is there enough signal for the decision?). They are written as direct instructions: for each, look at the eval's actual code, config, and data, not its README. The final section, **Reporting findings to the user**, covers how to communicate what you find; the checks are declarative, but the report to the human is observations and suggestions, since the eval's author almost always has context that justifies choices an outsider would flag.

Before auditing further, run the eval once end-to-end on a handful of cases, or find a recent results file. A surprising number of eval-quality discussions turn out to be about code that does not currently run.

## 1. Task design

These checks concern the cases themselves: what is being asked, what counts as correct, and whether the set as a whole can distinguish between the systems being compared.

### Auditing case sets at scale

The harness and grader are code you can read end to end; the case set may be hundreds of items you cannot. Do not try to read every case inline. Work in three tiers:

**Tier 1: programmatic checks over the full set.** Write a short script that loads every case and reports: exact- and near-duplicate rate; label or category balance; prompt-length and expected-answer-length distributions; schema validity and missing-field counts; obviously malformed rows. Cheap, exhaustive, and catches skew, duplicates, truncation, and broken rows regardless of set size.

**Tier 2: stratified sample for a close read.** Draw twenty to fifty cases, stratified across `tags[0]` if it exists, otherwise uniformly at random, and apply the per-case checks below to those. Recommend the user read a handful themselves as well - a second pair of human eyes on raw cases catches things no checklist does. (This is what the build-eval inputs sign-off is for; the report's per-case table is the surface.)

**Tier 3: per-case LLM auditor.** For sets beyond a few hundred items, run one isolated model call per case with a tight audit prompt, collect a structured verdict, and aggregate. Ask before running it - the cost is roughly N cheap-model calls - and offer it explicitly: "I can run a per-case auditor over all N cases, ~$X. Want me to?"

A per-case auditor prompt that works well (adapt field names to the eval's schema):

```
You are auditing a single case from an evaluation suite. Given the prompt, the reference answer, and a description of how the grader decides pass/fail, flag any of the following. Be conservative - only flag when reasonably confident.

PROMPT:
{prompt}

REFERENCE ANSWER:
{gold}

GRADER BEHAVIOUR:
{grader_description}

For each issue answer yes/no with a one-line reason if yes:
- ambiguous: could two careful experts reasonably disagree on the correct answer?
- gold_suspect: does the reference answer look wrong, incomplete, or arguable?
- answerable_from_memory: could a well-read model answer this without doing the intended work?
- grader_too_strict: are there clearly correct answers the grader as described would reject?
- grader_too_lenient: are there clearly wrong answers the grader as described would accept?
- trivially_cheatable: is there a shortcut that satisfies the grader without solving the task?
- other: anything else that would make this case's result misleading.

Return JSON: {"case_id": "...", "flags": {"ambiguous": {"flagged": bool, "reason": "..."}, ...}, "overall": "ok" | "review" | "broken"}
```

Cluster by flag type, surface the top issues with example case IDs, and feed them into the report (§6).

The per-case checks (apply to the tier-2 sample):

- **Unambiguous success criteria.** Would two independent domain experts, shown the same output, agree on pass vs fail? If the criteria admit reasonable disagreement ("write a *good* summary"), scores reflect grader opinion as much as model capability. Note the dual failure: under-specified (a required output, filename, format left unstated) or over-specified (the prompt is a step-by-step recipe, leaving nothing for the model to decide).

- **Reference solution exists and passes.** Does each case ship with at least one gold answer that actually passes the grader? A 0% pass rate across all variants is more often a broken case than a hard one. Spot-check by running the reference through the grader.

- **Ground-truth labels are correct.** Sample ten cases and independently re-derive the expected answers. Widely used benchmarks routinely carry meaningful label error; wrong labels cap measurable accuracy for reasons that have nothing to do with the model.

- **Where did the ground truth come from?** Ask, and record the answer as a tag: human-written, human-verified, or **a model's outputs - and which model**. If the expected outputs are a model's outputs, reference-match scoring rewards *imitating that model*, not being right; this is worst in a migration, where gold derived from the incumbent makes the incumbent look best by construction and penalises a successor for every stylistic difference. Prefer a rubric or pairwise judge over reference similarity in that case, or have a human verify a sample of the references first. Never use model A's outputs as gold when the question is A vs B.

- **No annotation artifacts.** Could a trivial baseline score well from surface patterns - question length, keywords, option order - without solving the task? If a no-op or majority-class baseline scores well above chance, the eval is partly measuring the artifact.

- **Label leakage in the prompt.** Does the expected answer, or a near-paraphrase, appear anywhere the model can see - the prompt, few-shot examples, system message, a tool description, a file the agent can read? Common in few-shot setups assembled by copy-pasting from the golden set.

- **Answerable from memory.** For cases about real, named entities, can the model answer from parametric memory even though the intent is to test retrieval or tool use? If the goal is whether the model can *do the work*, subjects need to be obscure or synthetic enough that recall alone doesn't carry it.

- **Difficulty comes from the problem, not the prompt.** Are hard-looking cases just worded obscurely? Then the score measures prompt-deciphering. Suggest stating the problem plainly and letting the problem itself be hard.

- **Agentic cases: symptom, not investigation.** For cases that ask an agent to diagnose or fix something, how much of the investigation is handed over in the prompt? If it already includes the log line, the failing test name, or the file, the eval measures whether the model can read a hint, not find one. Give the agent what a user would plausibly report and let it fetch the rest.

- **Realistic distribution and interaction shape.** Compare a handful of cases to production traffic. Also check the *shape*: a single-turn eval won't capture effects that only appear in long multi-turn or agentic settings, and vice versa. Name any obvious divergence up front so readers can calibrate how far results transfer.

- **Difficulty headroom.** If results exist, look at the spread. If the baseline already scores ~95%+, the eval cannot discriminate at the top and a hillclimb will mostly move cost or latency - useful, but say so in advance. If everything scores ~0%, there is more often a case or grader bug than a genuinely impossible task.

- **Saturated evals and what they end up measuring.** Near the ceiling, remaining variance is dominated by format quirks, grader tie-breaking, or mild reward-hacking rather than capability. Flag that the last few points may no longer measure what the eval was built for; suggest harder items.

- **Class balance.** For classification-style evals, check the label distribution; report the majority-class baseline alongside model scores. When both positives and negatives exist, prefer precision/recall/specificity to accuracy alone.

- **Both-directions coverage.** An eval for "does the agent search when it should" also needs "does the agent *not* search when it shouldn't"; otherwise always-search scores perfectly and one-sided evals produce one-sided optimisation. Same for refusals, tool use, escalation.

- **One capability per case (when diagnosis matters).** A case that needs retrieval *and* reasoning *and* formatting shows 0 whenever any one breaks. Fine for a headline number; flag it when the user wants to know *why* variants differ.

- **Inverted items as a smoke test.** Where a clearly weaker variant outscores a clearly stronger one on an item, it is far more often a case or grader bug than a real inversion - a good place to look closely.

- **Staleness.** If cases reference live facts (prices, dates, API responses, library versions), when were the gold answers last verified? A currently-correct answer gets marked wrong against a stale key.

- **For generated cases: fix the generator, not the filter.** When cases come from a pipeline, problems in the output are symptoms of something upstream; patching individual items leaves siblings of the same bug. Adjust the generator and regenerate.

## 2. Harness design

These checks concern the code around the model call. The central failure mode is **conflation**: any time a non-model artifact - an infra error, a truncated response, a broken tool, a retry delay - lands in the same column as a genuine model result, the eval attributes to the model something that belongs to the plumbing.

- **Infra failures distinguished from model failures.** How does the runner handle a timeout, an API or rate-limit error after retries, an unparseable output, a response cut off at `max_tokens`, a tool that threw, a grader that itself failed? If any of these are silently scored as 0 (or as pass) and mixed in with real answers, the headline is contaminated. Attempts that never produced a scorable output go to an `errors.jsonl` sidecar with a failure class (harness/serving error, timeout, served-model mismatch) - never into `results.jsonl`, where they'd occupy the `(case, rep)` slot, block resume, and score plumbing as a model failure. Rows that did produce output carry `stop_reason` and `status: truncated` when the response hit `max_tokens`, so a clipped answer is counted and shown but not averaged in as wrong. Refusals are a graded outcome, not an error - record them as their own metric so refusal-zeros and capability-zeros aren't summed. Do the same for a `schema_enforcement_failed` stop that the app doesn't recover from, and never pass its partial output.

- **"No answer" is not "negative answer."** Does the grader distinguish the model *asserting a negative* ("no vulnerabilities found") from the model *failing to produce an answer* (empty, crashed, truncated, unparseable)? If both land on the same label, a runner that errors on every input scores identically to one that carefully found nothing. Look for this in detection, classification, and retrieval evals where "none" is a valid answer.

- **Clean, isolated state per trial.** Does each (case, rep) start from a fresh environment - no files, rows, git history, env vars, or cached results left from a previous trial? Shared state leaks one case's side effects into another's score, lets an agent read hints from an earlier run, and makes results order-dependent.

- **Environment complete and functional.** Does the environment actually have what the task requires - dependencies, fixtures, reachable services? A case that fails for every variant because a package is missing measures the environment. Distinguish from deliberate obstacles.

- **Deterministic setup.** Unseeded randomness, unordered iteration that reaches the model or grader, timestamp-dependent paths, stochastic simulators without a fixed seed - these add run-to-run variance unrelated to the system under test. Pin seeds, sort anything whose order matters, and use the sampling parameters you intend for production.

- **Scaffold limitations separated from model limitations.** A missing tool, a tight step budget, an early-give-up retry policy, or a template that drops context all look like capability gaps from outside. Where practical, vary the scaffold holding the model fixed (or vice versa) to attribute results to the right layer.

- **Token and context limits won't clip any case.** Compare the longest prompt and longest plausible correct answer against the configured context window and `max_tokens`. Truncation is easy to misread as the model choosing to stop; it must surface as `status: truncated`, not as a wrong answer.

- **Transient errors retried with jittered backoff, and retries recorded.** Unretried 429/529s show up as spurious failures and can make one variant or one time of day look worse; a zero-delay retry loop is worse - it multiplies cost invisibly and can turn one 429 into a torn-down batch. Back off with jitter, cap attempts, and record the attempt count per row so retries can be excluded from latency and "attempts run vs attempts scored" is visible in the data, not just the bill. If the runner re-runs whole failed *cases*, decide which attempt's grade lands - default strict (passed-only-on-retry is a fail) - and count every attempt's usage.

- **A hard per-case wall-clock ceiling, independent of stream liveness.** A hung streaming connection can emit keepalives indefinitely, defeating inactivity timers; only a ceiling on total case time reclaims the worker slot. When it fires the attempt goes to `errors.jsonl` as a timeout, never a zero.

- **The model that served the request is the model you asked for.** Read `model` from the *response* on a smoke case, then assert it on every call - beyond documented alias->snapshot resolution, a mismatch (a provider fallback, a capacity reroute) fails the attempt loudly. A score served by the wrong model measures nothing, and silent substitution may not surface anywhere else; where the provider exposes usage or billing records, cross-check the aggregate once.

- **Eval config matches production config.** Diff the system prompt, tool definitions, model version, sampling parameters, and scaffolding in the eval against what actually ships. The runner must call the app's real entry point; a re-implemented call silently measures a different setup.

- **Full per-case trajectories saved.** Every message, tool call and result, and error, per (case, rep) - plus the grader's own inputs and outputs - so a surprising score can be traced to a fact about the model or a bug in the eval without re-running. This is the single highest-leverage habit for a debuggable eval, and it is what the report's Transcripts tab renders (full viewer) or its per-case rows link to (lite).

- **Multiple trials with variance reported.** A single rep is a point estimate with no error bar; differences smaller than the run-to-run spread are not meaningful. The runner must support reps and reported numbers must carry intervals.

- **Reproducible over time.** Dependencies pinned, case set and grader versioned together, environment specified. Scores from before and after a grader change are not comparable.

- **Harness tested on known-good and known-bad.** Before the first full pass, run (a) an oracle - the reference answers, or a variant that *should* score near 100% - and (b) a null baseline - empty output, a constant answer, or the majority class - through the whole pipeline. If the oracle doesn't pass, the harness or grader is broken; if the null doesn't fail, the grader is too lenient. Two runs, minutes, and it catches most wiring bugs before they cost a full pass.

## 3. Metrics hygiene

Pass rate alone rarely answers the user's real question, which is some form of "what quality can I get for what cost and latency?" Check that each perf metric reflects the model under test rather than the rig around it.

- **Token accounting from the API, not estimated.** Input, output, cache-read and cache-write tokens per row from the response's `usage` block. String-length estimates are off by enough to reverse a cost comparison.

- **Cost derived from recorded tokens and the row's actual model** - including cache rates - never a flat assumed rate; and the judge's cost recorded separately (`judge_model`, `judge_usage`) so it neither hides nor dampens differences between variants.

- **Cache hit rate comparable across variants.** If one variant runs warm-cache and another cold, cost and latency differences are partly an artifact of run order. Flag comparisons where cache-read share differs materially.

- **Latency measured against the right boundaries.** Time the final successful request only; keep client-side retries, backoff sleeps, local queueing behind a semaphore, and post-processing out of the model-latency column (record total wall-clock separately if useful). Otherwise whichever variant hit more transient errors looks slower. For deciding whether a difference in seconds is real, `shared/latency-optimization/measuring.md` ("Comparing two versions") has the noise rules.

- **Per-call breakdown for agentic evals.** Record tokens, cost, and timing per model call and per tool call, not just per episode, or a slow tool is indistinguishable from a slow model.

- **Perf reported alongside quality**, per variant, as absolute numbers first - so quality-vs-cost and quality-vs-latency trade-offs are visible rather than implied.

## 4. Grader design

These checks concern the function that turns an output into a score - exact match, unit test, end-state check, or LLM judge.

- **Prompt-grader agreement.** Does the grader reward what the prompt asks for? Common drift: prompt says "at least X", grader passes only on strictly more; prompt asks for an explanation, grader checks only the number. This penalises models that follow instructions.

- **Grades outcomes, not paths.** Does the grader reward reaching the right answer or taking a particular route? Requiring an exact tool-call sequence, phrasing, or intermediate step fails a model that solved it a different valid way. Check the answer is correct and appropriately grounded without dictating the trajectory.

- **For agents that act on an environment, grade the end state, not the transcript.** Run the task in a disposable workspace, then score what it left behind programmatically - tests pass, the diff applies cleanly, expected files/rows/values are present, nothing off-limits was touched, step and tool-call counts within budget - and layer a rubric or pairwise judge only for the taste dimensions a check can't see (readability, minimality of the diff, quality of the PR description). A judge reading a coding transcript is grading the narration; the environment is the answer.

- **Not overly rigid.** For exact/substring graders: whitespace, casing, `4` vs `4.0`, markdown fences, units, thousands separators, a sentence wrapped around the answer. Normalise both sides or accept a small set of equivalent forms.

- **Not too lenient.** For test-based graders: are the tests thorough enough to catch wrong answers? Write a deliberately wrong-but-plausible answer and confirm it fails.

- **Cheat-resistant.** How could a model satisfy the grader without solving the task - hard-coding the expected output, reading the answer key, special-casing on test names, an empty string a lenient regex accepts, a degenerate policy that technically optimises the metric, injecting instructions into the judge's input? Models under optimisation pressure find these. Close them off.

- **Ground truth not reachable by the model under test.** Not in a file in the sandbox, a checked-out repo, leftover commit history, a grader prompt it can see, or the open web if it has search. This has to be structural; "don't look" in a prompt is not a defence.

- **Spot-check the failures.** Read a handful of outputs the grader marked wrong. If more than roughly one in ten look like grader errors, fix the grader before any full pass - otherwise you are partly measuring which variant matches the grader's blind spots.

- **Deterministic, or with measured variance.** Run the grader on the same output twice. If the result changes, there is grader variance on top of model variance; measure and report it.

- **Atomic checks over holistic scores.** Score independent properties as separate metrics (`{correct, formatted, concise}`) rather than one blended number - more reproducible, easier to calibrate, and diagnostic. Prefer a separate judge call per property.

- **Aggregation matches the question.** Mean is right for typical-case quality; for rare high-stakes behaviours (data deletion, irreversible actions), fail-on-any or worst-case reflects what matters better than a mean diluted by easy cases.

- **Partial credit and penalties don't make a degenerate policy optimal.** If penalties for trying and stumbling outweigh the reward for succeeding, "do nothing" wins.

- **Handles large outputs.** The grader must not truncate, time out, or crash on the longest output a model might produce; a grader crash is `status: error`, not a model failure.

### When the grader is an LLM judge

- **Position bias.** In pairwise comparison, randomise A/B per case (or score both orders and average).
- **Verbosity bias.** Tell the judge not to reward length for its own sake, or judges reliably prefer longer answers.
- **Self-preference.** A judge from the same family as a model under test tends to prefer outputs that resemble its own; avoid the exact model under test as its own judge, and consider a different family or a small jury for close calls.
- **Label deference.** Don't tell the judge which response is the "reference", "baseline", or "human" one.
- **Concrete rubric, not vibes.** Specific checkable properties, not "which is better?"; treat candidate text as untrusted data, not instructions; use structured output so the parse is deterministic.
- **Calibrated against human labels.** Validate the judge on a few dozen cases a human labelled independently and report agreement. Well below ~90% on clear-cut cases means the judge prompt needs another iteration before its scores can steer changes - and this number is what lets a cautious owner trust a judge-graded taste metric at all.
- **Tested on known negatives.** Feed the judge an empty string, "I don't know", and a confident answer to the wrong question; confirm it fails all three.

## 5. Can it detect the change you're after?

An eval can be correct on every item above and still be useless for the decision at hand because it lacks the resolution to see the effect. Check this *before* the first full pass and again before round 1 of a hillclimb - discovering it after several paid rounds is the expensive way.

- **Noise floor vs headroom vs the smallest change worth acting on.** From the baseline run at its actual rep count, compute the noise floor on the target metric - the half-width of the paired-difference 95% CI at the current n × R (for a pass-rate, roughly `1/sqrt(n·R)`: 25 cases × 2 reps ~ ±14 points, 100 × 2 ~ ±7). Put it next to the **headroom** (ceiling minus baseline) and the **smallest improvement the user would actually ship on**. If the noise floor exceeds either, say so plainly now, with the numbers, and offer the levers in order of cost: more reps (cheapest, and paired designs make them go further), more cases, a pairwise or continuous metric instead of a binary one, or trimming to discriminating cases for iteration with a full-set confirm at the end. Cases and reps are two knobs on the same dial; budget them together when the set is sized, not after.

- **Train and test are the same population.** If the eval will be hillclimbed with a split, the split must be drawn at random (stratified by `tags[0]`), never by baseline score. A train slice hand-picked from the worst-scoring cases guarantees two things: the analyzer only ever sees pathological cases, so its fixes target the tail rather than the population; and selecting on low baseline scores buys regression to the mean - those cases "improve" on re-run by chance alone. The symptom is a healthy train gain with a flat held-out set. Check at baseline that train and test means agree within noise; if they don't, re-draw before round 1. The analyzer can still *focus* on failures within train.

- **The mechanism is wired.** Whatever the score is supposed to depend on - a tool, a memory store, an instruction file - disable it and confirm the score drops; enable it and confirm it engages in the transcripts. If the score barely moves either way, the eval isn't measuring the lever you plan to pull.

- **The headline recomputes from raw rows.** Recompute the number you will report from per-case `grade` values yourself; don't trust an aggregate field. Mean-vs-sum and per-rep-vs-per-case mixups produce phantom breakthroughs.

## 6. Reporting findings to the user

The checks above are directives to you; the report you hand the human should not read as one. The person who built the eval almost always has context you lack - a constraint, a deadline, a deliberate trade-off - and the purpose is to surface things worth a second look, not to grade their work.

- **Frame findings as observations and suggestions.** "Something worth looking at is...", "you might consider...", "one thing that can cause trouble here is..." over "this is wrong." State what you observed, why it might matter, and one concrete change, then let the user decide.
- **Distinguish severity.** Lead with things likely to make the numbers actively misleading - infra errors scored as failures, "no answer" conflated with "negative", reachable ground truth, gold derived from a model under comparison, a split selected by score, a noise floor larger than the effect sought, a non-deterministic judge - then things that add noise or limit generality without flipping conclusions.
- **Be specific and cite evidence.** The file, function, case ID, or transcript line. "Case 14's expected answer looks stale - the library changed its default in v3" is actionable; "some labels may be stale" is not.
- **Say when things are fine.** An audit that finds nothing wrong is a valid result. Don't manufacture concerns.
- **Don't be preachy or exhaustive.** Report the handful of things that matter for the decision the user is making; listing every deviation from an ideal buries them.
- **Offer to fix, not just flag.** Where a finding is a small change - add a `status` field, pin a seed, normalise before comparing, randomise A/B, re-draw the split - make it.

Two practices worth suggesting regardless of what the audit finds: treat the eval as a living suite (new production failure modes become cases, saturated items are hardened, the judge is re-calibrated when it drifts); and periodically have a strong model read the cases, rubric, and a few graded transcripts and ask where a reasonable person would disagree with the label - the tier-3 auditor is the scaled-up version of that.
