# Hill-Climbing on an Eval

> **If you arrived via `/claude-api hillclimb`:** this is the right file. Work through the steps in order - Steps 0 and 0.5 are hard prerequisites; Steps 1-2 feed the plan sign-off you need before the loop starts. Don't summarize this guide; execute it.

This guide is for iteratively improving a Claude-powered app against a fixed eval: run the eval, read the failures, change something in the codebase, run again, and repeat until the score stops moving or the budget runs out. It picks up where eval-building leaves off - the user has a way to measure; now they want to move a number: usually the quality score up, but just as often cost or latency down while quality holds.

The loop itself is simple. What makes it work or not is discipline: reading the actual transcripts rather than pattern-matching on summary stats, knowing which change produced which effect, keeping a clean record of what was tried, and not fooling yourself by tuning on the same cases you score on. **The number that matters at the end is the test-set delta versus the starting point** - improvement on the cases you read while iterating is not the result, it's the process. Those are the things this guide is opinionated about. Everything else - what to change, how many rounds to run, when to stop - is the user's call, and you should ask rather than assume.

Stay recommendation-forward - propose a concrete default with every question so the user can just say "yes" - and treat the plan sign-off at the end of Step 2 as the minimum approval you need before the loop starts. How often to check in during the loop is one of the Step 2 questions; don't ask it separately here.

> **Talking to the user.** These steps are your execution plan, not a script to narrate. Keep user-facing messages short and outcome-focused: what you ran, the score, what you'll try next, a path or link to open. Don't walk the user through which step you're on, which files you're writing, or internal bookkeeping unless they ask. One concise update per round is enough; put detail in `report.html` and `narrative.md`, not the chat. When you need a decision - what's in scope to change, which change to try next, whether to spend another round - use the `AskUserQuestion` tool rather than free-text prose: batch up to four related questions into one call, give each two to four concrete options with your recommendation listed first and labelled "(Recommended)", and don't add your own "Other" option - the tool appends a free-text one automatically. If `AskUserQuestion` isn't available (headless runs), fall back to one short question at a time.

> **Run the eval command in the background; keep the conversation free.** An eval run can take minutes to hours - don't make the user sit through it, but don't wrap it in a subagent either. Each round, do the quick parts yourself in the main session - apply the change, write `vN/change.*` - then launch the runner - the eval command itself, not an `Agent` - as **one `Bash` call with `run_in_background: true`** and a `timeout` that covers the run (normally at most 7200000 ms; with no `timeout` a background command may be stopped after 30 minutes; if the runner is stopped at its limit, re-launch the same command - resume is idempotent). You'll get a completion notification when it exits; meanwhile stay available for the user's questions and, when useful, spawn the analyzer subagent (Step 4) - the only subagent this loop uses. When the runner finishes, **verify on disk before trusting the notification**: `vN/results.jsonl` should have N×R rows and `vN/summary.json` should exist; if rows are short, re-launch the same command (resume is idempotent at (case, rep), so it picks up where it stopped). Then regenerate `report.html` via the report builder (full or lite, per build-eval.md), tell the user the score and the path, and pick the next change - via `AskUserQuestion` if the Step 2 cadence has you checking in now, otherwise just state it and proceed. Before the first unattended round, show the user the exact runner command and ask them to allow it for the session, so a permission prompt can't stall a round nobody is watching. Be clear with the user about what that allowlist entry is: it is the security boundary for the loop - whatever that command executes runs under their standing approval - so keep it to the one runner command, and keep the runner's dependencies pinned (a lockfile, `npm ci`). The scaffold's harness-integrity gate is a change detector layered on top, not a second boundary: the runner hashes itself, any lockfile beside it or in the directory it is run from, plus `_state.json.harness_paths`, and exits 2 when the hash differs from the one last recorded with `--approve-harness`, so a round that edits a listed harness file - by accident or by an analyzer proposal - stops the next run until the user has seen the diff and said OK. It does not cover `node_modules/`, interpreter or SDK versions, or any file not listed in `harness_paths`, and it cannot stop an agent that can already write anywhere the user can; the allowlist scope is what does that. Never pass `--approve-harness` from an unattended round; it is the user's to run. If you're running headless (`-p` / SDK) there's no conversation to keep free. In a one-shot `-p` run, run the eval in the foreground, because background work is stopped when the run ends; in an SDK session that stays open, launch it in the background exactly as above. When the user asks how a run is going, answer from the runner's own progress line (the scaffold prints `k/N done ... ~Ns left` every 30 s and mirrors it to `vN/progress.txt`) - one line, not a narration.

---

## Step 0: Confirm there's a runnable eval

Ask the user:

> Do you have an eval script for this flow - something I can run from the command line that exercises the app against a fixed set of prompts and prints a score?

If yes, ask for the command and where it writes its per-case results. Also ask whether the runner retries failed cases - and if so, which attempt's grade, transcript, and usage land in the results; score strict per attempt (a case that passed only on retry is a fail unless the user decides otherwise) and make sure retry attempts show up in cost accounting rather than being silently absorbed. Make sure the eval measures the outcome you're trying to improve, not just a behavior you assume correlates with it. If you're using a behavioral proxy because the real outcome is too expensive to measure every round, say so up front and run the winner on the real eval once at the end. **Each eval run must capture, per case: the full transcript, `model`, `usage` (input/output/cache token counts), and the grade dict** - not just an aggregate score. The transcript and the score for a case must come from the *same* model call; don't re-run the model separately to collect a transcript and then grade a different sample. Search the user's codebase for an existing runner or wrapper for this eval that already persists those fields before building anything new. Run it once to confirm it works and see the output shape (or work from a recent results file if one's handy). Then **read `shared/evals/eval-audit.md` and run it against the eval** - cases, runner, grader - reporting per its §6; an eval that wasn't built by `build-eval` hasn't had these checks, and Step 0.5 below is the must-pass subset, not the whole list.

If no, **stop here**. Hill-climbing without an eval is just editing and hoping. Route the user to `/claude-api build-eval` (read `shared/evals/build-eval.md` and run that flow), and come back when there's a script and a baseline number.

If the reason for hill-climbing is a model migration - the user wants to move to a newer Claude model and tune their prompts for it - read `shared/model-migration.md` alongside this guide so your proposed changes account for the new model's breaking changes and behavioral shifts.

---

## Step 0.5: Prove the eval can be climbed

A runnable eval (Step 0) is not yet a *trustworthy* one. Before you spend a round, rule out the possibility that the harness is lying to you - a hill-climb on a broken measurement is worse than none, because you'll "improve" an artifact, declare victory, and ship nothing. `eval-audit.md` (loaded in Step 0, or by `build-eval` if that's how the eval was made) is the full checklist; the checks below are the ones that must pass before round 1, each of which has silently wrecked a run:

- **Prove the eval can detect the win you're after.** From the baseline at its actual rep count, put three numbers in front of the user: the **noise floor** on the Step 1 target (paired-difference CI half-width at the current n × R - `eval-audit.md` §5 has the arithmetic), the **headroom** (ceiling minus baseline), and the **smallest improvement they'd act on**. If the noise floor is bigger than either, the loop cannot show a real in-scope win no matter how good the changes are - say so now, not after five rounds, and offer more reps, more cases, or a finer-grained metric before starting.
- **Prove the mechanism is actually wired.** Whatever the score depends on - a memory store the agent writes to, a tool it should call, a file it should read - run a one-off probe that it takes effect end-to-end before you trust any score: write a value and read it back through the same path the eval uses, or confirm the tool actually shows up in the agent's tool list. If the eval comes back as though the mechanism does nothing, check the wiring before concluding "the model can't do this."
- **Recompute the headline number from raw per-case results.** Don't trust an aggregate field in a manifest - recompute the number you'll report from the per-instance values in `results.jsonl` yourself. Mean-vs-sum and similar aggregation mixups produce spectacular phantom results that look exactly like a breakthrough until you hand-check them. A too-good-to-be-true number is a measurement bug until a manual cross-check says otherwise; make the cross-check a step, not a lucky catch.
- **Spot-check the grading on the baseline failures.** For a handful of the lowest-scoring baseline cases, read the model's actual output, the judge's reasoning, and the expected value: did the judge grade fairly, and is the ground truth correct? A wrong rubric or wrong expected value will send every round chasing a harness fix for a measurement error. If you find one, fix the rubric/GT and re-grade the baseline in place (re-run the judge on the stored transcripts - no model re-run needed) before round 1. While you're there, triage *every* zero-scoring baseline case: classify each as harness error vs. grader verdict (read the per-case error field or errors sidecar, wherever the runner records failures), and exclude the harness-error cases from the scored denominator before round 1. Spot-check the graders your gates depend on: confirm each reads the artifact the agent actually writes, and that nothing outside the fixture can flip it (host repo state, pre-seeded files, wall clock) - a grader that escapes its fixture measures the environment, not the agent.
- **Verify what served the requests and how the runner retries.** Run one smoke case and read `model` from the *response*, not your config - silent server-side substitution invalidates every comparison - and confirm request retries back off with jitter and are counted, not absorbed. `runner-scaffold.mjs` asserts both by default; a user-supplied runner needs the check (`eval-audit.md` §2-3).

- **If the artifact you score is generated from the artifact you tune, measure its build variance first.** Some flows put a stochastic generation step between the lever and the score: the prompt you're iterating on *builds* something - a memory store, a retrieval index, a synthesized corpus - and the eval then scores reads against the built thing. When that build runs once per variant and every rep reads the same build, reps and their CIs measure only the noise of scoring a fixed build; the build's own run-to-run variance is sampled once per variant, invisible to every gate, and can be the larger term. Before round 1, rebuild the baseline artifact two or three times with the prompt *unchanged* and score each build the same way: the spread across those no-change rebuilds is the floor a one-edit effect has to clear. In one climb, three builds of the same prompt spanned ~7 points against rescore noise near ±1.4 on the train mean - every edit had been compared against a single baseline build, and the loop could not tell any of them from the default. If the build spread exceeds a plausible one-edit effect, build K times per variant and compare build-pooled means, or move the lever closer to the score; adding reps over one build can't see it.

If the flow spawns subagents, also confirm the parameters you're iterating on - model, effort, prompt - actually reach every subagent and that traces capture their turns; a knob that silently doesn't propagate makes every round on it a no-op.

If you have a choice of which eval or slice to climb on, **pick the one with the most signal per token**:

- **The mechanism must actually drive the score** - disable it and re-run; if the score barely drops, the eval isn't measuring what you're tuning, and no amount of tuning will show up.
- **Low run-to-run variance at small rep counts** - if the baseline's per-rep scores swing widely, a "win" is indistinguishable from variance. Raise reps or pick a calmer slice rather than chasing noise.
- **An inspectable mechanism** - prefer an eval where you can *see why* a variant won (an artifact it wrote and reused, a tool-call trace) over a black-box delta you can't attribute and that may not generalize.

---

## Step 1: Agree on the goal, what to change, and how it's wired in

**First, the goal.** "Make the number go up" is only one of the things a hillclimb is for, and the loop behaves differently for each - so always ask before anything else, via `AskUserQuestion`, listing the metrics and perf fields the eval actually records:

> What should this hillclimb optimize?
> - **Raise `<headline metric>`** (Recommended when the eval is new and the score has obvious room)
> - **Cut cost per request** - hold `<headline metric>` within noise of baseline
> - **Cut latency** - hold `<headline metric>` within noise of baseline
> - **Move to `<other model>`** and recover `<headline metric>` on it

The answer sets three things for the rest of the loop: the **primary target** the analyzer is pointed at each round (Step 4), the metric the **stopping condition** is phrased against (Step 2), and the **guardrails** - every other recorded metric becomes a must-not-regress-outside-noise constraint rather than something to improve. If the goal is cost or latency, make sure `cost_usd` / `latency_s` is in `_state.json`'s `perf_fields` whether or not it was picked as a display column in build-eval - the goal forces the column. Record the goal in `_state.json` (e.g. `"approve_each_round": false,
  "goal": {"target": "cost_usd", "direction": "lower", "hold": ["accuracy"]}`) so a resumed session doesn't silently revert to climbing the score.

Then ask which part of the app is on the table:

> What do you want me to iterate on? For example:
> - The system prompt
> - A specific skill or instruction file the agent reads
> - Tool descriptions
> - Model choice or API parameters (`effort`, `thinking`, `max_tokens`)
> - The agent loop / harness code itself
> - All of the above - whatever moves the target
>
> And is there anything that's off-limits - parts of the prompt or code I should leave alone even if I think changing them would help?

Record the answer. This defines what you'll be editing each round; the off-limits list is a hard constraint. Also have the user name the **harness paths** - the runner script, grader, and any file the eval command executes - and record them in `_state.json.harness_paths` (repo-relative); the runner refuses to start when any of them changed since the user last ran it with `--approve-harness`, so an unreviewed edit to a listed file surfaces as a stopped round rather than a silently different eval (the gate detects changes to the files it digests - the session allowlist for the runner command is the boundary itself). If the user says "whatever moves it," that's fine - but still ask about off-limits, because there's almost always something (a compliance disclaimer, a tone requirement, a tool that's contractually required). For a cost or latency goal, model choice and API parameters (`effort`, `max_tokens`, caching) are usually the biggest levers - make sure they're explicitly in or out.

If the target is a skill or instruction file, confirm **how it reaches the model during the eval**: is it appended directly into the system prompt (which isolates "is the content good?"), or loaded through the app's real skill-discovery path (which also tests "does the model find and use it?")? Both are valid and they measure different things - ask which one the user wants, and make sure the eval runner matches.

Two things you can choose freely unless the user objects: the model that *reads transcripts and proposes changes* doesn't have to be the model under test - using a stronger model for diagnosis is often worth it - and the proposed changes don't have to be prose. If a concrete helper script, a code snippet, or a worked example would guide the model better than another paragraph of instructions, write that instead.

---

## Step 2: Agree on a stopping condition (and a budget, if cost matters)

Ask via `AskUserQuestion` how many rounds to run before checking back in:

> One pass over the full set is N cases × R reps on `<model>`, roughly ~Y minutes. How many rounds before I check back in?
> - **Until plateau (Recommended):** keep going until the Step 1 target improves by less than delta for K consecutive rounds (K >= 3 - two flat rounds is too few to call a plateau), or a guardrail metric regresses outside noise, then report.
> - **One round at a time:** propose, run, report, ask again. Pick this to steer each change.
> - **N rounds:** run N, report, ask whether to continue. (User types N.)

This is both the stopping condition and the check-in cadence - the loop runs autonomously between check-ins.

Set delta above the noise floor from Step 0.5 - a stopping threshold finer than the eval can resolve never fires honestly.

**If reducing cost is itself the Step 1 goal** - not just a ceiling on this loop - read `shared/evals/cost-hillclimb.md` before planning rounds: it narrows this guide's loop to the cost objective, with a lever search order (caching health -> prompt audit -> a model × effort staircase walk -> prompt climb on the frozen model -> a down-left re-probe -> a registered joint confirm), pre-registered adoption gates, and cost-specific stopping rules. (`shared/cost-optimization.md` is the no-eval checklist for the same goal; inside this loop, follow `cost-hillclimb.md`.)

**If cutting latency is the Step 1 goal**, read `shared/latency-optimization.md` before planning rounds, then `shared/latency-optimization/search.md`: it measures model, effort and thinking together and then tries the other changes in combination on the best of those, which one change per round can't do. Use this loop for its saved state, and to climb prompt-text changes once that search has fixed the model and effort. That guide's rules win here: the quality bar the user set there rather than this loop's "within noise of baseline" (the two coincide only when the user gave no bar), its tasks set aside and final re-run, a fixed concurrency for timed runs rather than a maxed-out one, and the noise rules (`shared/latency-optimization/measuring.md`) this loop's deltas must clear (interleaved configurations, three full passes for the configuration you keep and for the baseline it is compared with, a fixed measuring client and path, and "can't tell" reported as such). In each row's `latency_s`, record that task's value on the wait that guide settled on (for time to finish, the whole task's seconds; for a first-token metric, the first call's). Compare configurations at the chosen percentile, computed yourself from results.jsonl, because the report's latency column is a mean. The runner scaffold's `latency_s` leaves out retry waits and failed attempts, so record those separately when retries may be part of the slow tail.

**If the user asks what the loop will cost or gives you a budget**, also present the **total loop cost** - baseline plus every planned round - and get a ceiling. Estimate it from real numbers, don't guess:

1. From a recent results file (or a small sample run if none exists), sum the `usage` fields across all cases, including judge calls if model-graded.
2. Multiply by the per-token prices for the user's provider - the Current Models table in `SKILL.md` is first-party; ask or look up if they're on Bedrock/Vertex/etc. Cached reads are ~10× cheaper than base input. This gives the cost of one pass at one rep.
3. Measure wall-clock for that pass - time a real run end-to-end and scale; don't estimate.
4. Add a rough allowance for the per-round analysis turns - typically small relative to the eval itself.

Present `(N + 1) × R × $X` and ask what total spend they're comfortable with. If they hesitate, offer the levers: fewer rounds, fewer reps, a cheaper judge model, or trim to the discriminating cases (rank by cross-rep variance from the baseline run, keep the top K, then run the full set on baseline + winner at the end to confirm). Whatever they pick, the default inside the loop is still to run the **same** set every round; never silently subset it to fit. **The N, R, and case count you present must be what you actually run** - if reps/split later push the total above the approved ceiling, mention it before proceeding.

When the goal is cost and the candidate change is prompt text, price the instruction itself first - its per-request input tokens × requests per case, against the predicted saving; some candidates disqualify on paper before you spend a round.

### Get the plan approved

Before you touch any files, confirm the plan with the user and get a clear yes. Three pieces:

- **A scope table** - two columns, "will change" and "won't touch," populated from Step 1. The user should be able to glance at it and know exactly which files and knobs are in play.
- **Who applies changes** - by default you apply each round's change and the user reviews the result; offer the alternative of **showing each round's diff for a yes/no before it runs** (recommend it when the artifact is customer-facing copy, legal/medical/regulated content, or anything the user said a human must own). Record the choice as `_state.json.approve_each_round`.
- **A short approach paragraph** - how you intend to run the loop. For example: *"Each round I'll have a fresh analyzer read the train traces and propose one change; I'll apply it, rerun the full set, and post a status table. I'll spend rounds only on changes big enough to show above the eval's noise floor - a rewritten section or a new rule, not a reworded line. Early on I'll try different levers (tool descriptions, the system prompt, `effort`) to find where the headroom is. Running 8 rounds max."*

Don't make the user ask for this; produce it by default. It's what lets them trust the loop enough to let it run without checking in every twenty minutes.

---

## Step 3: Set up state, split the data, and take a baseline

The loop will run for multiple rounds, possibly across multiple sessions. Keep state on disk so it survives interruption and so the user can see the history. If the user already has a results directory and file layout from a prior eval, **keep theirs** - what matters is that each run produces the per-case data from Step 0 (full transcript, `model`, `usage`, grade dict, all from the same model call); the layout below is the default when starting fresh. Otherwise, create a working directory - `.claude/hillclimb/<flow-name>/` is a reasonable default, but put it wherever fits their repo - with this layout. **The report generator reads this tree directly**, so the file names and field names below are an exact contract, not a suggestion:

```
.claude/hillclimb/<flow>/
  _state.json            # loop state + report config - shape below
  metrics.md             # free-text rubric (markdown) - what each metric means; the full viewer renders it
  narrative.md           # model-authored running exec summary - rewritten after every round; final version in Step 5
  trajectory/
    scores.tsv           # derived by the report builder (full or lite): per-case mean of the primary metric, one column per round
  baseline/
    results.jsonl        # one JSON object per (case, rep) - shape below
    summary.json         # per-variant header - shape below
    traces/
      <id>_rep<k>.json   # full transcript, one file per rep, every case (the analyzer is handed only the train ones - Step 4)
  v1/
    change.md            # what changed this round and why (from the analyzer)
    change.patch         # the actual diff applied to the codebase
    results.jsonl  summary.json  traces/<id>_rep<k>.json
  v2/
    ...
```

**`_state.json`** - everything here is optional except the split ids; `metrics` and `perf_fields` let you override what the report infers from the data. `best.round` is 0-indexed (0 = baseline). If the eval has multiple metrics, **the first `binary`-kind metric (else `metrics[0]`) is the report's headline** - order the list accordingly. `goal` records the Step 1 answer - the metric or perf field the loop is optimizing, its direction, and the metrics it must hold - so `best` is picked against the goal, not blindly against the headline:

```json
{ "current_round": 2, "reps": 2,
  "goal": {"target": "pass", "direction": "higher", "hold": ["cost_usd"]},
  "approve_each_round": false,
  "best": {"round": 1, "test_score": 0.70},
  "train_ids": ["case_01", ...], "test_ids": [...],
  "harness_paths": ["eval/run-eval.mjs", "eval/grade.mjs"],
  "harness_sha": "...written by the runner on --approve-harness; never edit by hand...",
  "metrics": [
    {"id": "pass",      "kind": "binary", "label": "Pass"},
    {"id": "quality",   "kind": "judge"},
    {"id": "verbosity", "kind": "float",  "better": "lower"}
  ],
  "perf_fields": [
    {"id": "cost_usd",  "label": "Cost",    "unit": "$"},
    {"id": "latency_s", "label": "Latency", "unit": "s"}
  ],
  "prices": { "my-custom-model": {"in": 2.0, "out": 8.0} } }
```

**`results.jsonl`** - one line per case per rep, **appended as each case completes** so a crash doesn't lose finished work. `grade` can be a bool, a number, or a `{metric_id: number}` dict; `explanation` is an optional `{metric_id: "judge reasoning"}` sibling for judge-kind metrics. Put the full prompt text in `prompt` (the report shows it). `tags` is ordered - `tags[0]` is the primary grouping key. Record `model` from the response, not from config - `cost_usd` is derived from each row's `model` × `usage` (plus `judge_model` × `judge_usage` when present), so a model swap can't carry a stale rate and the runner doesn't compute cost at all. The full viewer does that derivation when it is on disk; otherwise compute `cost_usd` per row yourself when you report, with the recipe in build-eval.md § Before the first paid call (the "If the user asks what this will cost" bullets: Current Models prices in `SKILL.md`; cache writes at 1.25× input, cache reads at 0.1× input) - that is where the status table's `$/run` and `spend` come from. The adapter is forgiving on input: `prompt_id` may also be spelled `id` or `case_id`, and if `_state.json` omits `metrics` they're inferred from the union of grade keys. Perf keys are read by exact name:

```json
{ "prompt_id": "case_17", "rep": 0, "prompt": "...full prompt text...",
  "tags": ["topic-a", "hard"],
  "grade": {"pass": 1, "quality": 7.2, "verbosity": 3.0},
  "explanation": {"quality": "Cites two sources; balanced."},
  "model": "claude-opus-5-6",
  "latency_s": 12.4,
  "tool_calls": 2, "web_searches": 1,
  "usage": {"input_tokens": 1200, "output_tokens": 480} }
```

Two more optional per-row keys the report understands: `attachments` (a list of `{kind: "image"|"file"|"url", ref, alt?}` shown alongside the prompt) and `meta` (an arbitrary dict surfaced in the transcript header).

**`summary.json`** - per-variant header for the report, not aggregate stats (the report recomputes those from `results.jsonl`). All optional; `target` is one of `"system_prompt" | "skill" | "tools" | "code"`:

```json
{ "description": "Enable web_search tool",
  "target": "system_prompt",
  "suspicious": "val lift not replicated on a second seed" }
```

**`traces/<id>_rep<k>.json`** - the verbatim conversation as a JSON list of `{role, content, thinking?, name?}` turns where `role` is `system | user | assistant | tool_call | tool_result`.

The `traces/` directories are what the analyzer reads between rounds. Keeping them per-round with one file per rep means that by round 3 the analyzer can diff `baseline/traces/case_17_rep0.json` against `v2/traces/case_17_rep0.json` and see exactly what behavior changed. `trajectory/scores.tsv` is the at-a-glance cross-round view: one row per case, one column per round, cell = that case's mean primary-metric score - derived by the report builder (full or lite, identically) from the `results.jsonl` files, so the runner doesn't write it and it can't drift.

**Make artifacts visible.** If the flow consumes or produces visual or structured artifacts - input images or PDFs, computer-use screenshots, generated HTML/SVG/plots, files the model wrote - make sure a human reviewing a case can actually see them, not just a filename - rendered in the Transcripts tab with the full viewer, opened from the referenced path otherwise. The full viewer has prebuilt slots for this; the runner just fills them:

- **Input artifacts** - on the `results.jsonl` row: `"attachments": [{"kind":"pdf","ref":"baseline/inputs/case_3.pdf","alt":"source doc"}]`. Renders above the first user turn.
- **Output artifacts** - on the trace turn that produced them: `{"role":"assistant","content":"...","attachments":[{"kind":"html","ref":"v2/out/case_3.html"}]}`. Renders below that turn. Write the artifact to disk under the variant dir and `ref` it relative to the flow root.
- **Rich content in the response text** - fenced ` ```html `, ` ```svg `, ` ```json ` blocks in an assistant turn's `content` get a "> Render" toggle automatically; nothing extra to write.

The full viewer renders `image`/`svg` inline, `html` in a sandboxed scrollable iframe, `pdf` in the browser's native viewer, `json`/`text` in a `<pre>` - each with a Hide/Show toggle. Anything else (`file`: docx, pptx, ...) shows as a download chip. Paths under ~2 MB are inlined into `report.html`; larger ones stay as download links so the report doesn't balloon. **One slot per artifact**: when a turn has `attachments`, the viewer suppresses its inline-render toggle for fenced blocks in that turn's text - so put the output in `attachments` once and the response text stays plain source. The lite report renders none of this - it links each trace file, and the analyzer and the user open the `ref`'d files directly - so keep every `ref` relative to the flow root either way. If a flow needs something the prebuilt viewer doesn't cover, edit `report/frontend/atoms.jsx` (`ArtifactView`) and rebuild via `frontend/scripts/build.sh` (the frontend sources are not extracted with this skill).

**Split the prompt set so the analyzer can't overfit to the number you report.** The analyzer reads transcripts to propose changes - it will, by design, fix the specific cases it sees. The score you report must come from cases it never read. How you carve that depends on how many cases you have; pick the lightest structure that gives a held-out number you can trust:

- **Default - train / test.** *Train* is the set whose transcripts the analyzer reads each round. *Test* is everything else: scored every round alongside train, never opened by the analyzer; its score picks the winning round and is the headline. **Draw the split at random, stratified by `tags[0]` - never by baseline score.** Train needs enough failures to show a pattern (a handful to a couple dozen), but get them by making train big enough, not by hand-picking the worst cases: a train slice selected for low scores means the analyzer only ever sees pathological cases and tunes for the tail, and those cases regress toward the mean on re-run anyway - a healthy train gain with a flat test set is the signature. After the baseline, check that train and test means agree within noise; if they don't, re-draw before round 1. The analyzer can still *focus* on the failures within train.
- **Small set, or a cross-case metric** (pairwise ordering, ranking - anything that fragments inside a slice). Don't split. Score the whole set every round, lean on **reps** to tighten the noise, and have the analyzer read a few targeted failure transcripts rather than a fixed slice. Label per-round scores in the report as **directional**: an improvement that holds across reps is real signal, but with no held-out set the headline is an iterate-on number, not a publish number.
- **Large set** (~150+ cases) where you want a final number untouched by round selection: optionally carve a third *validation* slice - scored each round to pick the winner - and hold *test* back until the end. For most evals the extra bookkeeping isn't worth it.

Be honest with the user about what their split can and can't tell them. For a binary pass-rate the 95% CI half-width is roughly `1/sqrt(n·reps)` - 25 test cases at 2 reps is about ±14 points, 50 at 2 reps about ±10 - so show that number for their set and let them choose; reps and test-size are two knobs on the same dial. Whatever they pick, record the IDs in `_state.json` exactly as they appear in `baseline/results.jsonl`'s `prompt_id` (a runner that sanitizes ids for file paths keys its rows on the sanitized form), fix the split once, and don't change it.

**Reps per prompt** is the other knob. Model outputs vary run-to-run, and repeating each prompt tightens the estimate - especially worth it on a small set, or whenever the Step 2 budget has room. Offer it and let the user pick the count; if they choose more than one, record results as "k of N reps passed" rather than a single pass/fail. Don't default this silently in either direction. Reps tighten only the noise they re-sample - a runner that reuses a once-built generated artifact across reps leaves its build variance untouched (see the Step 0.5 rebuild check).

**Isolate ground truth from the model under test.** If the eval has reference answers, rubrics, or expected outputs, make sure they are **not reachable from the model's context** - not in its system prompt, not in a tool result it can read, not in a file its code-execution or bash tool can open, not in a fixture its container mounts. Keep them in the grader only. This has to be structural; "don't look at the answers" in a prompt is not a defense, and an agent under optimization pressure will eventually find a `cat evals.json` that wins the game without playing it. If the user's existing eval stores prompts and answers in the same file, split it before the first round. And if the eval derives from a public benchmark and the agent has web or network tools, the answers are also reachable *through the internet* - public mirrors of the benchmark often include solutions. Screen every passing transcript for fetches of the benchmark's repo or solution mirrors (and consider blocking egress to them); treat a pass accompanied by a solution-hosting fetch as invalid, and don't assume any automated contamination check will catch it.

**Handling non-text payloads in traces.** Don't embed raw base64 or binary blobs in the trace text - they bloat the file and render as noise. Instead, write each image or binary payload to a sidecar file and put a markdown reference at the point in the turn where it appeared - `![](<path from flow root>)` for an image, a link for anything else - so the report shows a thumbnail and the analyzer can still open the real file. Only fall back to a bare placeholder like `<[binary: 12kB]>` when the payload genuinely isn't worth keeping.

**Baseline.** Run the unmodified app across **the full set** at the chosen rep count, and record it in `baseline/` and in `_state.json`. Record an environment fingerprint with it - repo commit, lockfile hash, local patches or stubs, disabled tools, model id - and re-verify the fingerprint before each round's run: a changed fingerprint means re-baseline, because the comparison is broken either way. If time or an environment change later separates the baseline from a round, score a no-change control alongside the candidate and gate against the control, not the stale baseline number - identical-code drift of a few points between measurement days is common; where a stochastic build sits between the lever and the score, the control must re-run the build, not just the scorer. The control re-run also estimates the same-environment flip rate for free; don't set a keep gate inside that noise floor (Step 2's threshold sizing). (If cost matters and the pinned reps/split push the total above the Step 2 ceiling, mention it before this run.) You can run the report builder (full or lite - Step 4 has the invocation) on the flow directory now if you want a look: with only a single variant on disk (just `baseline/`, or no `_state.json` yet) the full viewer shows only the Evals and Transcripts tabs - the Summary tab auto-hides until there's a second variant to compare.

---

## Step 4: The loop

Each round is: **analyze -> apply -> run -> record**. Two rules are non-negotiable throughout: only the train split's transcripts are ever read, and neither the eval set nor the budget changes without going back to the user.

**Analyze.** If the next change is already clear - the user named a specific fix, or the last round's result points straight at one - skip the analyzer and write `vN/change.md` directly. Otherwise spawn **one fresh analyzer subagent** (the Claude Code Task tool) and give it: the previous round's **train-split trace files** - the runner writes a trace for every case, so don't hand over the `traces/` directory; list the exact `vN/traces/<id>_rep<k>.json` paths whose `<id>` is in `_state.json.train_ids` (or copy them to a scratch directory) and tell the analyzer not to read anything else under `traces/` - the **train rows of `results.jsonl`** so it sees every metric's per-case score, the **train rows of `trajectory/scores.tsv`** so it sees how each case has moved across every prior round, the current version of the artifact being iterated on, the scope and off-limits list from Step 1, and **which metric this round is targeting** - on round 1 that's the Step 1 goal, along with the guardrail metrics it must hold. The analyzer scans the scores to pick which transcripts to read, reads however it likes - sort by the target metric, diff low vs high scorers, correlate across metrics, spot cases stuck flat across rounds - and returns a proposed change with a short rationale that cites the specific traces motivating it. Save that rationale to `vN/change.md`. A fresh subagent each round keeps the outer session from accumulating transcript content in its own context.

The outer session **does not read transcripts itself** - for choosing changes it sees scores only. That separation is the data-isolation guarantee: nothing from the held-out test set can leak into a proposed change, because the thing proposing changes never sees anything but train.

Three steers to pass the analyzer. First, **generalize, don't memorize**: the change should describe the failure *behavior*, not the failure *content* - pasting specific nouns or phrases from train cases into the prompt is the fastest route to an overfit change that helps train and does nothing held-out. Second, transcripts show what a block makes the model *do*, not what it prevents or enables without visible action - when proposing to remove something, name which cases you expect to regress, not just which recover. Third, it's fine - especially early on - for the analyzer to propose trying a different lever entirely (a tool description, an API parameter) rather than another wording of the same sentence; exploring where the headroom is can be worth a round.

**Spend a round only on a change the eval can see**, whether the analyzer proposes it or you write it directly. (A fix the user asked for by name still gets its round; say so in that round's status message if you expect it to land inside the noise floor.) A change whose effect is smaller than the Step 0.5 noise floor is kept or reverted largely by chance. So fix the targeted behavior at its root (rewrite the section that causes it, add the missing rule or capability) rather than rewording a line; effect is the measure, not diff length - one missing fact, a new tool or a different `effort` setting can be the whole fix. A fix can gain at most what the cases showing the behavior now lose: if no single behavior loses enough to clear the floor, treat it as a stall instead of inflating the change - run Step 4.5's categorization now, and in that round's status message offer more reps or cases, which is what lowers the floor. A root fix is still one change - one hypothesis about why cases fail, in one patch, kept or reverted whole, however many places it touches - not unrelated fixes bundled together (only Step 4.5's breadth pass does that, for gaps each too small to measure alone).

A sketch of the analyzer's prompt:

> Here is the current `<artifact>` we are iterating on. Below are the train-split rows from `results.jsonl` (each case's full `grade` dict) and the corresponding transcripts. **This round's target is `<metric>` (`<higher|lower>` is better); `<guardrail metrics>` must not regress.** The off-limits list is: `<...>`. Find the cases doing worst on `<metric>`, plus a couple doing best for contrast; name the single behavior that most often costs it, and propose **one** concrete change to the artifact as a unified diff; it may touch several places, but every hunk must serve that one behavior. Say how many cases show the behavior and how much `<metric>` it costs across them - a fix can gain no more than that. The noise floor on `<metric>` is about `<±X>`: if a full fix would still land inside it, say so instead of proposing a change; otherwise fix the behavior at its root (rewrite the section that causes it, add the missing rule or capability) rather than rewording a line. For every trace you cite as evidence, **quote the relevant lines verbatim** and append its trace file path (`<vN>/traces/<case_id>_rep<k>.json`) - and, if `report.html` was built by the full viewer, the deep link `report.html#tab=transcript&ex=<case_id>&cmp=<vN>&rrep=<k>` - so the user can open that exact rep with one click. Do not reference test cases.

When reading `trajectory/scores.tsv` to pick focus cases, filter to **train rows only** - feeding test-row movement back into the change proposal is a leak of the held-out signal.

**Apply.** (If `approve_each_round` is set, show the diff and one-line rationale and wait for a yes before running; a no counts as a reverted round with the user's reason recorded in `change.md`.) Before applying, do a **de-fluff pass** on the proposed change: cut anything that's a platitude, a restatement of default behavior, or advice with no operational content ("be careful," "think step by step"). Do this every round - fluff accumulates one reasonable-sounding sentence at a time. Then edit the actual files in the user's codebase and save the diff to `vN/change.patch` so it can be reverted cleanly (for a brand-new artifact with no prior version, diff against `/dev/null`). That patch is the round's record of what changed (and what the full viewer's diff drawer renders - click a variant row in Summary), so cut it against the user's real source paths - not a scratch copy under `.claude/hillclimb/` - so each hunk reads as an edit they can apply directly to their repo; if the loop is iterating on a temporary copy, diff the original file instead. Also snapshot the full post-change artifact - the system prompt, skill file, or whatever you're iterating on - to `vN/` (e.g., `vN/skill.md`) so each round is inspectable on its own without replaying patches. If the patch touches a path in `_state.json.harness_paths`, the next run will stop for `--approve-harness`: show the user the diff and wait for their OK rather than running the round unattended.

**Run.** Run the full eval - every case, at the chosen rep count. Running the entire set every round keeps every score in the history directly comparable. Keep the runner's concurrency maxed out (up to the rate limit) - the loop's cadence is gated on how fast each pass finishes - provided retries back off with jitter (Step 0.5); in a shared-quota environment, maxed-out concurrency with a hot retry loop converts someone else's burst into your zero-scores. Write per-case results to `vN/results.jsonl`, the aggregate to `vN/summary.json`, and every case's transcript to `vN/traces/<id>_rep<k>.json` (the train/test wall is enforced at hand-off - the Analyze step passes only the train files - not by withholding test traces from disk, which the report and Step 5's before/after pairs need). (`trajectory/scores.tsv` is regenerated by the report builder - full or lite - from those files; the runner doesn't write it.)

Three gates before a round's full pass - each costs at most one case, against a pass that costs all of them:

- **Premise-probe config levers.** When the round's change is a config-surface lever (a model parameter, a tool config, `effort` - anything validated server-side at create or call time) rather than prompt content, run one case first and confirm the lever is accepted - and, where the response exposes it, echoed back. A loud validation error is the cheap outcome; the expensive one is a runner that degrades the config error into retries or scored zeros and runs the full set anyway.
- **Print the resolved scope.** Before the pass, have the runner print what it actually resolved - case count × reps × model × estimated cost - and compare it to the approved plan. A dry run that resolves a different case count than the plan is a stop, not a warning.
- **Canary before an unattended or expensive pass** - run one case and compare its error and latency profile to baseline's; if degraded, hold rather than burn the round.

Infra health per round - retries, timeouts, served-model mismatches - is in `errors.jsonl`; a round whose error profile differs grossly from baseline's is void-and-rerun, not a comparable data point.

**Record and report.** Update `_state.json` (round number, and `best` if this round's test score beats it). A number you'll report - including privately-authored held-out cases and their raw results - must land in the recorded `vN/` layout, never only in a run log. If the session or machine is ephemeral (a CI runner, a remote session), also copy each round's `vN/` to storage that survives it. Don't report a round's score until every case has landed - partial reads can show a sign that flips when the batch finishes; if you must report mid-run, flag it as `N/total`. After every round, write the status table (row layout below) at the top of `narrative.md` and keep it current - it is the per-round record, on disk even when the run is headless - then report in chat a one-line headline ("v3 test 0.71 -> 0.74, change: <one line>"). With the full viewer, follow the headline with a pointer to `report.html#tab=summary` instead of the table - the Summary tab is exactly this table, sortable and with the diff drawer one click away. With the lite report, which shows only the primary metric, paste the markdown table under the headline, since it is what carries the guardrail, perf, `$/run` and `spend` columns. `$/run` and `spend` come from `cost_usd` (Step 3: derived by the full viewer when it is on disk, otherwise computed by you from each row's `model` × `usage`). If tracking spend against a budget, cumulative spend is `sum(cost_usd)` over every `vN/results.jsonl`, plus the billed `usage` recorded on failed attempts in each variant's `errors.jsonl` sidecar (failed spend is still spend) - never a maintained counter. The row layout:

> | round | change (one line)    | test  | train | s/turn | out toks      | tool calls   | $/run          | spend  |
> |-------|----------------------|-------|-------|--------|---------------|--------------|----------------|--------|
> | 0     | baseline             | 0.62  | 0.60  | 19.8   | 480           | 3.1          | $2.60          |  2.60  |
> | 1     | when-to-search rule  | 0.70  | 0.73  | 19.5   | 492 (1.0×)    | 4.2 (1.4×) (up) | $2.97 (1.1×)   |  9.70  |
> | 2     | effort=medium        | 0.68  | 0.71  | 11.2   | 310 (0.6×) (down)  | 3.0 (1.0×)   | $1.40 (0.5×) (down) | 12.90  |
>
> Best so far: round 1 (test 0.70). Next: combine round-1 rule with `effort=medium` and re-check latency.

After each round is scored, also **rewrite `narrative.md`** - a model-authored running exec summary of every harness change and its effect so far, not just this round's. Read all of the `vN/change.md` rationales and `vN/summary.json` results and write one short paragraph that says which variant is currently winning and *why*, in terms of the changes ("v4 has the best recall, but v3's prompt tightening traded a little recall for precision and nets the higher overall score"). Overwrite it wholesale each round - it's a snapshot of the story so far, not an append-only log. Keep the current status table above the paragraph. The full viewer's NARRATIVE panel renders this file, and without the full viewer `narrative.md` is the file to open - either way, keeping it current means the user (or a resumed session) can read the state of play at any point in one screen.

Alongside the status table, regenerate the **HTML report** so the user can drill in visually: run the report builder on `.claude/hillclimb/<flow>/` - `shared/evals/report/build-report.mjs` when it is on disk, else `shared/evals/report/build-report-lite.mjs` (both paths relative to this skill's base directory), with `node` or `bun` (the selection line and the no-runtime fallback are in build-eval.md §Report builder). The full viewer writes a self-contained `report.html` into the flow directory (exec-summary table and trend charts, side-by-side transcript comparison, and the per-round diffs); the lite builder writes a summary table plus per-case rows with the primary metric per round and links to each trace file. Both write `trajectory/scores.tsv`. It reads the same `summary.json` / `results.jsonl` / `traces/` / `change.*` files you just wrote, so there is nothing extra to produce - run it **after the round's runner has exited**, not while it's still appending (the partial variant's row would show scores from however many cases have landed so far - the full viewer badges it as a partial `N/M cases` run, the lite report just shows the lower case count - don't publish either). **The report is there for when the user wants it, not news to deliver:** give its path once after the baseline and again in the final summary, end each round's status message with the path as a bare last line, and otherwise don't bring it up - no remarks on its size, its notes, or that they should open it - unless the build exits non-zero or they ask. If they ask for more than it shows (with the lite report that could be a chart, the diff on the page, or a dashboard), build that as an extra page beside `report.html`, never in place of it, per `shared/evals/report/SCHEMA.md` §Pages beyond `report.html`; don't offer one unprompted. **Re-apply the Step 0.5 spot-checks to the new round's row - in the status table and, with the full viewer, the Summary tab - before pointing the user at it**: every metric and perf column present, plausible, and consistent with this round's change - a `$0.00` cost, `0.0s` latency (or the `usage` / `latency_s` fields behind them missing from the rows), or a column that didn't move the way the change predicts is a runner bug, not a result. Also spot-check that one transcript renders as distinct turn cards rather than a single text blob (full viewer) or that a linked trace file is a JSON list of `{role, content}` turns (lite). The rest are full-viewer features: `build-report.mjs <flow> --check` flags the common trace-format mistakes without rendering; `build-report.mjs --index .claude/hillclimb/` writes an `index.html` linking every child flow's report when several flows run in parallel; and a run directory of a different shape takes a small adapter per `shared/evals/report/SCHEMA.md` - typically a few dozen lines: assemble `Turn[]` from your raw content blocks, compute `RepResult.perf` from `usage`, declare your metrics - handed to `render()` directly.

**Every metric that informs your recommendation must be on the record - on the rows, in the status table, in the report - before you make the call.** If, mid-loop, you compute a new metric in a scratch script and it changes which variant you'd pick, stop and fold it in: add it to the runner's grader so every row carries it, declare it in `_state.json` under `metrics`, re-grade the existing variants in place so the comparison is apples-to-apples, and rebuild the report and the status table - *then* recommend. The user must be able to verify every number behind your recommendation from the flow directory alone (`report.html`, `narrative.md`, the `vN/` files), without your chat history. For metrics that are inherently aggregates - inter-rep consistency, or anything else computed across cases rather than per-row - the same rule holds: put a per-variant comparison table in `metrics.md` so the record carries the comparison (the full viewer renders it), not just your prose description of it.

If the grader is a model-as-judge and the score jumps by more than the change could plausibly explain, **treat it as suspicious before treating it as good news**: spot-check a handful of outputs by hand, show the user, and confirm the judge isn't rewarding a surface pattern the change happened to introduce. Record the concern as a one-line `suspicious` string in that round's `summary.json` so the concern stays attached to the variant (the full viewer shows it as a warning badge). An LLM judge being gamed looks exactly like a breakthrough until you check.

**Separate "did the mechanism engage" from "did it help."** Track a leading indicator of the mechanism firing - how often the agent wrote to memory, called the tool, produced the artifact - as its own column, distinct from the score. It's the in-loop counterpart to the Step 0.5 wiring probe: the probe proved the mechanism *can* work; this proves it *did* this round. A score that moved while the engagement rate didn't is probably noise or a harness artifact - find out which before stacking another change on top.

If train went up and test didn't, the change overfit to the cases the analyzer read - revert it and try a different angle next round. If a round regresses on train too, revert before the next round rather than stacking changes on top of it. If train went *down* but test went *up*, treat it as noise at low rep counts - keep the change only if the pattern repeats on a second run. On ties, prefer the later round.

**Decide.** Check the stopping condition from Step 2. Treat the budget as a **guide, not a wall**: as you approach it with the score still climbing or an obvious idea untried, say so and offer to extend rather than stopping cold. Conversely, if several consecutive rounds haven't moved the score *outside noise* - point estimates drifting but intervals overlapping - you're likely at a plateau even though the numbers look like they're climbing: run Step 4.5's categorization before another content round. To tighten a variant's interval, append more reps to its `results.jsonl` (and baseline's, for a fair comparison) and rebuild - the report recomputes from whatever rows are there; no new round directory needed. Otherwise, once the Step 1 goal has plateaued, offer to change the target before stopping: pick the guardrail metric or perf field with the most headroom that hasn't been tried, and run another round with the analyzer pointed at it under the constraint of not regressing what's already won - but ask first, since the user set the goal and may consider it done. Only stop when no metric has obvious room, or report best-so-far and ask. If the user asked for check-ins and you've hit the interval, report and wait. Otherwise, loop.

---

## Step 4.5: When the loop stalls, categorize before grinding

The analyze -> apply -> run loop assumes each failure is caused by the artifact you're tuning. Once the easy content gaps are filled, that stops being true - remaining failures increasingly come from the grader, the harness, the artifact's structure, or plain variance, and another content round can't move them. The tell is **two or three consecutive rounds where the test score hasn't cleared the noise band** despite changes that should have helped. When that happens, stop iterating content and spend one round categorizing instead.

Spawn a fresh analyzer subagent (same isolation as Step 4's Analyze) to bucket every remaining train-split failure by root cause, reading each transcript far enough to tell which:

| Bucket | Tell | What to do instead of another content round |
|---|---|---|
| **Artifact gap** | Model never had the fact it needed; transcript shows it guessing or searching | This is the loop's home turf - keep going |
| **Grader disagreement** | Model's output looks correct to you but the grader marks it wrong; or the prompt and the rubric ask for different things | Fix the grader, then re-grade *every* variant in place from stored outputs. Before overwriting, compare old vs new grades - how many cases moved, and did the variant ranking change? If the previous best is still the best and its lead over baseline held, keep going. If the ranking flipped or the lead collapsed to noise, the prior rounds were tuned to the wrong signal: show the before/after table and propose restarting the loop from baseline. |
| **Harness / infra** | Case errored before the model produced a scorable output - auth failure, timeout, rate-limit, env setup. Some harnesses *score* the failure instead of erroring it: zero-scored cases whose transcripts carry infra markers (retries exhausted, stall ceilings, empty outputs) belong here too | Fix the harness; exclude errored cases from the denominator until then. For scored-in zeros, decide the handling rule before comparing scores |
| **Structural** | The content exists in the artifact but the model didn't reach it; or the same review finding recurs across rounds; or one dimension (a language, a provider) underperforms regardless of which feature you target | Reorganize - consolidate duplicated facts into one table, split a monolith file, fix the routing - rather than adding more of the unreached content |
| **Variance** | Pass<->fail flips between identical-code runs are as large as the round-over-round delta | You're at the noise floor on this lever. Report best-so-far; offer to raise reps or change target |

A failure that fits none of these is itself a signal: the artifact you're tuning may not be the bottleneck for that slice - offer to change target rather than forcing it into a bucket.

Write the bucket counts to `vN/change.md` in place of a content diff for that round, and tell the user: N of the remaining M failures aren't artifact gaps - here's what each cluster needs. Then dispatch per bucket rather than running another content round against all of them.

Two patterns this surfaces that the per-round analyzer can't:

- **The long tail.** The analyzer's "single behavior that most often costs the grade" is worst-bucket-first and never reaches a tail of many small buckets each costing one or two cases. If categorization shows a dozen dimensions each contributing <=2 failures and none of them have artifact coverage, a one-shot **breadth pass** - draft minimal coverage for every uncovered dimension in parallel, apply all at once - covers more ground in one round than the serial loop will in ten. This deliberately breaks one-change-per-round: the dimensions are independent, the question is coverage not attribution, and no single one would move the score enough to measure on its own.
- **Mid-run grader drift.** Step 0.5 proved the eval was trustworthy at the start. A rubric that's subtly wrong for one feature, or a canonical answer that's gone stale, won't show up as an implausible jump - it shows up as a feature that won't move no matter what content you add. When one bucket resists three rounds of content that looks correct to you, re-read its rubric before writing round four - and if you do change it, re-grade everything, quantify the shift, and decide with the user whether the existing rounds still stand.

---

## Step 5: Report and hand back

When the loop ends, put the codebase at the version that won on test. The headline is the **test-score delta, baseline vs winner** - you already have both numbers from the per-round runs. (If Step 3 chose no split, report the whole-set delta and label it **directional**; if it chose the optional three-way split, run the held-back test slice now on baseline and winner only.) Rewrite `narrative.md` one last time as the final status table (kept on top, as in Step 4) followed by the four-part exec summary - **Recommended change**, **Versus baseline**, **Why trust this**, **What else was tried** - then regenerate `report.html` one last time (full or lite builder, as in Step 4); it is the artifact you point the user at for per-case detail. In parallel, produce a short text report (in the user's PR description if they want a PR, or as a markdown file otherwise) - this is a **companion** to `report.html`, not a replacement, so point at it for transcripts (full viewer) or trace files (lite) and per-case detail rather than duplicating them inline. It covers:

- **Headline:** test score at baseline -> test score at the winning round, each with a confidence interval, and the delta. This is the result. Train improvement is supporting detail, not the claim. **If the test delta is within noise of zero - the CIs overlap, or a paired test over cases isn't significant - say so plainly and recommend not merging.** An honest "this didn't move the needle, here's what I'd try with more budget" is more useful to the user than a dressed-up marginal gain.
- **Per-round table:** round, one-line description of the change, train score, test score, and the guardrail columns with their baseline ratios. Flag only the deltas that clear noise; suppress or grey out the ones that don't, so the user's eye lands on what actually moved. The train vs test columns side by side are the generalization-gap trajectory - if they diverge round over round, say so explicitly.
- The changes that are actually applied to the codebase right now, each with its one-sentence "why" from `change.md`, and each tagged **`[REQUIRED]`** (fixes something broken - e.g., a parameter that errors on the target model) or **`[TUNE]`** (a judgment call that improved the score but that the user could reasonably decline). This lets the user accept the diff selectively.
- **A failure taxonomy, when zeros have mixed causes:** how many failures were refusals, harness or serving errors, and timeouts, versus genuine capability misses - a single rate hides it. And when the loop compared models, classify failures per model before quoting a gap: a failure mode only one model triggers (say, a tool-calling convention the harness rejects from that model) is a harness bug confounding the comparison, not a capability difference; report the gap with and without those attempts.
- **A second-model check, if the artifact will serve more than one model:** re-run the winner once on the other model(s) before recommending it, and report per-model numbers - failures are model-dependent, and a win measured on one model doesn't transfer by default.
- **Two or three before/after transcript pairs** - the same prompt under baseline and under the winning version, side by side - so the user can see the quality change with their own eyes rather than taking the number on faith. Pick cases that illustrate the behavior the changes were targeting.
- **What you'd try next.** Proactively list the concrete levers still on the table - "`effort=medium` looked promising on latency but I didn't re-tune the prompt for it; the `summarize` tool description is still vague; judge could move to `claude-sonnet-5-6`" - rather than waiting for the user to ask whether there's more. Include anything that seemed to need a bigger change than the target allowed.
- **The next workflow, where there is one.** If the Step 1 goal was neither cost nor latency and either still matters to the user, name `/claude-api cost-optimize` or `/claude-api latency-optimize`: each starts from where the money or the time goes rather than from the eval's failures, and uses this eval to check that quality holds.

The report is what lets the user trust the diff enough to merge it. Be specific about *why* each change helps; "reworded the system prompt" is not enough.

If the eval and flow directory aren't already committed, offer the same three-way choice as `build-eval.md` §Make it durable (commit eval / commit eval + transcripts / don't), with fresh file and size counts now that there are multiple rounds. Recommend committing the eval - the harness change going into this PR is only half the value; the other half is being able to re-baseline on the next model without rebuilding the eval.

---

## Failure modes to avoid

- **Touching the held-out set.** The split is the only thing standing between a real improvement and an overfit one. Don't open test transcripts, and don't let test-case content inform a proposed change - the analyzer reads train, the headline comes from test, and that wall is the result's credibility.
- **Leaving ground truth reachable.** If the model-under-test can read the expected answers from disk, the loop will eventually find that path and "win" without improving anything. Isolate answers structurally; don't rely on instructions. On a public benchmark, "reachable" includes the internet - a web-enabled agent can fetch a solutions mirror (see Step 3).
- **Trusting an implausible jump.** When a model-graded score leaps further than the change could reasonably explain, the likeliest cause is the judge being gamed, not the app getting better. Spot-check by hand before celebrating.
- **Climbing on an untrustworthy eval.** Skipping Step 0.5 means you might be tuning against a disconnected mechanism or a mis-aggregated headline number - "improving" an artifact and shipping nothing. Prove the mechanism is wired and the headline recomputes from raw per-case results *before* the first round.
- **Grinding content at a wall.** Adding more content for a feature that hasn't moved in three rounds, without first asking whether the failure is the grader's, the harness's, or structural. Step 4.5 is the check.
- **Averaging refusals into the score.** A safety refusal is not a capability failure, and a harness-killed attempt is neither. Record a failure class per attempt (refusal / harness-or-serving error / timeout / genuine failure), report refusal-zeros separately from capability-zeros, and pre-register the scrub predicate for anomalous zeros (e.g. completed with score 0 at a wall-clock and request count far below the task's normal floor), reporting raw and scrubbed - decide the rule before the scores exist.
- **Letting the platform shift under the loop.** If the serving platform or harness changes execution semantics mid-run - environment reuse, batching, defaults - rounds stop being comparable. Pin the runner and its dependencies for the whole loop, and verify the semantics you depend on from run artifacts (e.g. one environment per case) rather than assuming them.
- **Climbing on a gain you can't explain.** If the score moved but you can't point to the behavior that moved it - a shift in how often the mechanism engaged, specific flips in the traces - the "win" is as likely noise or a measurement artifact as a real improvement. Tie every delta to a mechanism; distrust the ones you can't.
- **Overgeneralizing from one case.** Seeing a pattern in a single failure and rewriting the whole prompt around it is the most common way to make the score go down. The analyzer should cite the traces that motivate a change, describe the *behavior* rather than pasting the *content* of the failures into the prompt, and scale the change to how many cases show the behavior, not to one vivid failure.
- **Untracked bundling.** Stacking several unrelated edits into one round's change means that if it helps you won't know which part did the work, and if it hurts you won't know which part to revert. One idea per round: one hypothesis about why cases fail, even when its patch touches several places.
- **Changes too small to see.** A change whose best-case gain sits inside the noise floor is kept or reverted largely by chance, and a string of them spends full passes learning nothing (Step 4).
- **Accumulating fluff.** Without the per-round de-fluff pass, prompts grow a sediment of vague, unfalsifiable advice that costs tokens and dilutes the instructions that matter.
- **Losing state.** If the session is interrupted, the next session should be able to read `_state.json` and the `vN/` directories and pick up exactly where this one left off. Write state after every round, not at the end. If the proposer/analyzer runs as its own long-lived session, its working artifacts - the traces and scores it was handed, and its rationale for each change - belong under the flow directory too, so an interrupted loop can reconstruct the proposer, not just the scores.
- **Editing off-limits content.** The user told you what not to touch in Step 1. A change that improves the score but violates a constraint the user stated is not an improvement.
- **Treating the budget as a wall (or ignoring it)** - when cost is a guardrail. Recompute cumulative spend from the `results.jsonl` files - plus the billed usage on any `errors.jsonl` failed attempts - and check it against the Step 2 ceiling every round. If you're going to exceed it, ask first. Equally, don't stop cold at the limit while test is clearly still climbing without *offering* to continue.
