# Claude Models on Google Cloud (Anthropic managed)

**Anthropic-operated** Claude API, reached through a Google Cloud project - Google credentials, Google Cloud IAM access control, and Google Cloud Marketplace billing. Request bodies, streaming, responses, and the `anthropic-version` / `anthropic-beta` headers are the Claude API's. The URL is not: see Required configuration. Model IDs are the Claude API's too (`claude-opus-5-6`, `claude-sonnet-5-6`) - **no prefix and no `@` date separator**. For per-feature availability, see `shared/platform-availability.md`.

> **Not the same as Google Vertex AI.** Google operates Vertex AI, and the docs now call Claude there "Claude Models on Google Cloud (Google managed)", part of Google Cloud's Agent Platform. It has its own endpoints, request format, and feature set, and its client is `AnthropicVertex`.

---

## Which one is the user on?

| What to check | This platform | Vertex AI |
|---|---|---|
| SDK client in the code | Name contains `GoogleCloud` (`googlecloud` in Go) | Name contains `Vertex` (`vertex` in Go) |
| Host in request URLs | `claude.googleapis.com` | A host containing `aiplatform`, such as `aiplatform.googleapis.com` |
| IAM roles | `roles/claude.admin`, `roles/claude.user`, `roles/claude.viewer` | Google's own roles for Vertex AI |

"Claude Models on Google Cloud" without the parenthetical covers both offerings. If that or plain "Google Cloud" is all the user says and none of these settles it, ask which one they use.

---

## Client & install

First-time setup (a Marketplace subscription, two services to enable, and an Anthropic organization) is on the docs page in `shared/live-sources.md`. Use the latest release of each SDK. The newest major versions send API version `2026-10-21`, which rejects some requests older code sends: see `shared/api-version-migration.md`. These clients are in beta.

| Language | Install | Client |
|---|---|---|
| Python | `pip install -U "anthropic[google_cloud]"` | `from anthropic import AnthropicGoogleCloud` -> `AnthropicGoogleCloud()` |
| TypeScript | `npm install @anthropic-ai/google-cloud-sdk` | `import { AnthropicGoogleCloud } from "@anthropic-ai/google-cloud-sdk"` -> `new AnthropicGoogleCloud()` |
| Go | `go get github.com/anthropics/anthropic-sdk-go/v2`; in a project still on the bare module path, `go get github.com/anthropics/anthropic-sdk-go` (v1.83.0 or later). Use one path for every import: mixing them doesn't compile | `import "github.com/anthropics/anthropic-sdk-go/v2/googlecloud"` (on the bare path, `import "github.com/anthropics/anthropic-sdk-go/googlecloud"`) -> `googlecloud.NewClient(ctx, googlecloud.ClientConfig{})` (returns `*googlecloud.Client` and an error) |
| C# | `dotnet add package Anthropic.GoogleCloud` | `using Anthropic.GoogleCloud;` -> `new AnthropicGoogleCloudClient()` |
| Java | `com.anthropic:anthropic-java` plus `com.anthropic:anthropic-java-google-cloud`, both at the same latest version | `AnthropicOkHttpClient.builder().backend(GoogleCloudBackend.fromEnv()).build()` (from `com.anthropic.googlecloud.backends`) |
| PHP | `composer require anthropic-ai/sdk google/auth` | `use Anthropic\GoogleCloud\Client;` -> `new Client()` |
| Ruby | `gem install anthropic googleauth` | `Anthropic::GoogleCloudClient.new` |
| Rust | `cargo add anthropic --features google-cloud` | `anthropic::platforms::google_cloud::Client::from_env()?` |
| `ant` CLI | See `ant` CLI below | No client to construct |

After construction, call the client as you would `Anthropic()` - `client.messages.create(...)`, `client.beta.sessions.*`, etc. Feature limits are in `shared/platform-availability.md`.

---

## Required configuration

| Value | Env var | Notes |
|---|---|---|
| Project ID | `ANTHROPIC_GOOGLE_CLOUD_PROJECT`, then `GOOGLE_CLOUD_PROJECT` | If neither is set, the project that Application Default Credentials reports, when the credential type carries one. |
| Workspace ID | `ANTHROPIC_GOOGLE_CLOUD_WORKSPACE_ID` | Required unless you set the base URL (`ANTHROPIC_GOOGLE_CLOUD_BASE_URL`): without either, the client raises an error. Organization-level routes (paths starting `/v1/organizations/`) and user profile routes (`/v1/user_profiles`) don't need it. Starts with `wrkspc_`. In the Claude Console, under Settings > Workspaces; a developer without Console access must ask someone who has it. |
| Location | `ANTHROPIC_GOOGLE_CLOUD_LOCATION` | Defaults to `global`. Leave it there. |

A value passed to the constructor wins over the environment: `project` and `workspace_id` in Python and Ruby, `project` and `workspaceId` in TypeScript and PHP, `Project` and `WorkspaceID` in Go, `.project()` and `.workspaceId()` on `GoogleCloudBackend.builder().fromEnv()` in Java, `Project` and `WorkspaceId` on `GoogleCloudClientOptions` in C#, `.project()` and `.workspace_id()` on `google_cloud::ClientBuilder::from_env()` in Rust.

**Never write the endpoint by hand in SDK code** - the client builds it from these values. For raw HTTP, take the URL from the docs page in `shared/live-sources.md`, send `Authorization: Bearer <Google access token>`, and send neither `x-api-key` nor `anthropic-workspace-id` (the workspace ID is in the URL).

## `ant` CLI

Use the latest `ant` (1.43.0 or later, and for `ant apply` the version in `shared/anthropic-cli.md`): versions before 1.39.0 ignore these settings and may send requests to the Claude API. Set the project and workspace ID as above, or pass `--google-cloud-project` and `--google-cloud-workspace-id`, and sign in with `gcloud auth application-default login`; `ant auth login` doesn't apply. Setting the project, workspace ID or location, by variable or flag, makes `ant` use this platform; `GOOGLE_CLOUD_PROJECT` alone doesn't.

Unset `ANTHROPIC_API_KEY`, `ANTHROPIC_AUTH_TOKEN`, `ANTHROPIC_PROFILE` and Anthropic's Workload Identity Federation env vars (`ANTHROPIC_FEDERATION_RULE_ID`, `ANTHROPIC_ORGANIZATION_ID`, `ANTHROPIC_SERVICE_ACCOUNT_ID`, `ANTHROPIC_IDENTITY_TOKEN`, `ANTHROPIC_IDENTITY_TOKEN_FILE`) and leave out `--profile`, `--api-key-stdin` and `--auth-token-stdin`, since each outranks these settings. Also unset `ANTHROPIC_WORKSPACE_ID` and leave out `--workspace-id`, which send a header this platform refuses. Then confirm with `ant auth status` that `Google Cloud` is the active credential. `--base-url` and `ANTHROPIC_BASE_URL` aren't used (`--google-cloud-base-url` or `ANTHROPIC_GOOGLE_CLOUD_BASE_URL` overrides the URL and receives the Google token, so unset a leftover one), and `ant beta:worker` isn't supported.

## Authentication

The SDK clients get a Google access token from Application Default Credentials: `gcloud auth application-default login` for local development, the attached service account on Google Cloud, or `GOOGLE_APPLICATION_CREDENTIALS` for a key file. Google's Workload Identity Federation and service account impersonation also work through Application Default Credentials. The identity making calls needs `roles/claude.user` on the project.

**There are no API keys here.** The SDK clients ignore `ANTHROPIC_API_KEY`, `ANTHROPIC_AUTH_TOKEN`, and `ANTHROPIC_BASE_URL`, and the Claude Console can't create keys for this organization.

---

## What to tell users

- Treat it as the Claude API: sections of this skill about the Claude API apply, except where this file or `shared/platform-availability.md` says otherwise. Do **not** apply Vertex AI's feature limits or use `AnthropicVertex`.
- Setup creates a new Anthropic organization, separate from any the company already has. Workspaces and Console settings don't carry over, and files, skills, batches, and Managed Agents resources stay in the old organization. A Zero Data Retention arrangement doesn't carry over either, and a beta limited to selected organizations needs the same access on the new one.
- Managed Agents works here through the client above. Access is checked when a session or deployment is created, not while it runs, so revoking an identity's access stops neither. To stop a running session, send it a `user.interrupt` event by itself; once it's `idle`, you can archive or delete it. To stop a deployment, pause or archive it: it doesn't re-check its creator's access on each scheduled run. MCP tunnels aren't available. For self-hosted workers, which you write yourself here, see `shared/managed-agents-self-hosted-sandboxes.md` -> What changes vs `cloud`; that file's steps for environment keys and the pre-built workers don't apply here.
- Most of the Admin API is not offered here (`shared/admin-api.md` -> Platform Restrictions). Of the predefined roles, only `roles/claude.admin` can open the Claude Console, which is reached from the Google Cloud console. When a task can be done either in the Console or through the API or `ant`, use the API or `ant`.
- This skill has no per-token prices for this platform, and whether the first-party prices in SKILL.md apply is unknown. US-only inference (`inference_geo: "us"`) has the same 1.1x multiplier as on the Claude API.
- A **403** can come from Google: check that `claude.googleapis.com` is enabled on the project and that the caller has `roles/claude.user` or `roles/claude.admin` (organization-level routes need `roles/claude.admin`). If both are fine, see `shared/error-codes.md` -> 403 Forbidden. A 404 `not_found_error` for a model means the organization doesn't have access to it, so use another model.
- Moving from Vertex AI: do the first-time setup and grant `roles/claude.user`, then replace the client, set the project and workspace ID, and replace the `@` before the date in older model IDs with a hyphen. Vertex AI's regional and multi-region endpoints have no match here (the location stays `global`), so check data-location needs first. For US-only inference, set `inference_geo: "us"` on each request.
