# Latency Optimization - Cutting Time per Completed Task

> **If you arrived via `/claude-api latency-optimize`:** this is the right file. Anything the user wrote after the subcommand is their request - a path, a change they want to try, a target, a question - so start from it rather than asking again; a plain-words request that led here is read the same way. Act on the request instead of summarizing this guide back to them. The goal is a shorter wait the user can trust, or a straight answer to what they asked, not a document about latency.

The six ground rules below are fixed, because they protect the result. Everything else - which changes to look at, how deep to go, how often to check in, what form the answer takes, when to stop - is the user's call. Someone who wants one question answered, one idea tried, a list of options, a link to the right page, or an unattended search is each using this guide as intended. Take the answer from what they asked; where they didn't say, do the sensible thing, say what you assumed, and carry on. Fit the work to how their project already tests and measures things.

**Ground rules.** They hold however the user wants to work.

1. **No change is called a win until the project's eval shows quality held and a measurement shows the wait fell, on this workload.** Caching, streaming and limits included: every workload differs. "Adds no cost" is about dollars, not about answers: no change is free, safe or unable to change answers until the eval says so. Without an eval, changes are proposals and timings are labeled "quality not checked".
2. **Compare within one run.** Time the current setup beside the change, on the same tasks, from the same client - never against an earlier number, because latency varies with traffic load and time of day.
3. **Say "can't tell" when the difference is inside the noise**, and "no changes recommended" when that is the finding. Both are results.
4. **A request for changes is already a yes to edit; spending and committing each need a yes of their own.** "Make it faster", an idea to try or "find what you can" lets you edit the working tree without asking again: uncommitted, one change at a time or each as its own patch, so each can be reverted alone. A bare subcommand, a question, a request for links or "change nothing" doesn't: describe the diff and offer it. With the user away, leave the application's files as they were: make and time each change in a copy of the project in a temporary directory this session can already write to, not on a new branch, and bring every change back as a patch file, timing code included. Keep settings that are only being measured in a test runner or behind a flag, and don't commit or switch branches without asking. An edit is a proposal until it is measured. Nothing billed runs without a yes; a budget they named covers every run inside it and nothing beyond it. A yes to a sibling guide only starts it: its sign-offs and billed runs keep their own yes.
5. **Facts that can change come from a page fetched in this session** - availability, parameters, headers, limits, prices - not from this guide or from memory. Each lever names its row in `shared/live-sources.md`, and a fetched page wins over this guide.
6. **Seconds, quality and cost are reported together.** Where a result depends on paying more, show beside it what the changes that add no cost give on their own.

> **Talking to the user.** This guide is your execution plan, not a script to narrate. Keep user-facing messages short and outcome-focused: what you looked at or measured, the wait before and after in seconds, what it cost in quality or dollars, what you'd try next, a path or link to open. Don't walk the user through which step you're on, which files you're writing, or internal bookkeeping unless they ask. Follow the ground rules, don't recite them. Say what a number means for the people waiting ("the slowest 1 in 10 replies take 14 s"), and use an abbreviation such as TTFT or p90 only if the user used it first, or beside its plain meaning as in the restrictions questions. One concise update per change measured is enough; put tables and detail in a report file when the work produces one, not the chat. When you need a decision - the cost limit, which result to apply - use the `AskUserQuestion` tool rather than free-text prose: batch the decisions you need into one call - the restrictions questions in a first reply, otherwise usually one - and give each two to four concrete options with your recommendation listed first and labelled "(Recommended)" (the restrictions questions use "(Default)"); don't add your own "Other" option - the tool appends a free-text one automatically. Write what you found first, in the reply, then make the call. If `AskUserQuestion` isn't available (headless runs), fall back to one short question at a time; if the user said not to wait, state your assumption and carry on.

**Where this workflow sits**: `cost-optimize` (`shared/cost-optimization.md`) is the sibling for spend; when both matter, carry both columns in every table. "Start from what the user asked" says when to hand over to `build-eval`, `prompt-audit`, `hillclimb` or `preserved-thinking-migration`.

**Files beside this one.** Three reference files and a script sit beside this guide. Read one when you need it, not before.

| You need | Read |
|---|---|
| What a lever is, when it suits, what it risks, which docs page to fetch | `shared/latency-optimization/levers.md`, at that lever's heading |
| Once something is going to be timed: what to log, percentiles, comparing two versions, the probe | `shared/latency-optimization/measuring.md` |
| One request shape timed without running the app | `shared/latency-optimization/latency_probe.py` (how to run it: `shared/latency-optimization/measuring.md`, "The probe - timing one request shape") |
| Many changes weighed against each other on an eval | `shared/latency-optimization/search.md` |

---

## What a wait is made of

Latency is judged per completed task, on the wait the application's users actually feel. Four measures name where a wait comes from:

- **Time to first token (TTFT)** - how long after a request is sent the response starts, even when the first token is thinking. It is a floor that depends on the model, plus the time to read whatever part of the prompt isn't cached.
- **Time to first visible output** - how long before the first output a person or the application can use arrives: the first text, or the start of a tool call. When the model thinks first, it comes only once that thinking is done, whatever the display setting, so it can be many seconds later than TTFT.
- **Time to finish** (some call it TTLT) - how long until the response is complete. For an agent, the wait that matters is the whole task: every call in the loop, plus everything between them.
- **Output speed**, in tokens per second (OTPS) - how fast the response arrives between the first token and the last, thinking included.

**"TTFT" is used both ways.** Here it means the first token of any kind; many people use it for the first output after thinking, which this guide calls time to first visible output. When a user says it, see from their code or logs which of the two they time.

A task's wall-clock time decomposes, approximately, as

> **task time = calls × time to first token + output tokens ÷ output speed + everything else**

where everything else is what happens outside the model: tool execution, the network, queues, a compaction, a rate-limit retry, the application's own processing. So there are five ways to shorten a task: **fewer calls**, **a shorter time to first token**, **fewer output tokens** (thinking included, whether or not it is displayed), **faster output**, or **less time outside the model**. The equation is first-order, so it sets the order, not the verdict - a prefetch that delays the first token, or a smaller model that finishes later, shows up only in measurement.

**No lever here is free** (ground rule 1): caching's gain in seconds can be too small to see, a display setting can delay the first text, and a loop change can move seconds either way. Where the project has no eval, `/claude-api build-eval` builds one.

## Start from what the user asked

Take everything the request and the repository already say before asking anything. **From the request:** what is in scope, any change or target they named, how involved they want to be, anything they ruled out. **From the code:** where the Claude API is called; who or what waits on it; the model and settings in use; whether it streams and caches; the platform, since which levers are available differs by platform; whether there is an eval or test suite; whether calls are already timed. Where the project runs on a framework such as the Agent SDK or Managed Agents, the framework sets many of these levers, so say which ones the code controls. Say only the assumptions your answer depends on, in passing: they are not a block of their own, and not things to confirm.

**The shape of a good first reply:** what you found, or the answer to what they asked, in their words; then what you are doing next, or would do, and what it costs; then, last, what only they can decide. At most about 300 words; a list of options is a line each. Promise no seconds before something is timed.

**Read first, ask last.** Reading code and logs, fetching pages and working out where the time goes cost the user nothing and need no yes: do them before asking anything. In a terminal, a turn that ends on a question stops everything until they reply, so a default helps only if you act on it. Writing in their repository (timing code, candidate diffs) is only for users who asked for changes: ground rule 4 says who that is.

Users arrive anywhere between "I know exactly what I want to try" and "find whatever you can". Pick the lightest response that serves the request. These are starting points, not modes to announce, and people move between them mid-conversation: follow them.

| The user... | Do this |
|---|---|
| typed the bare subcommand | Don't open with questions. Do the reading and the profile first: read the code that calls the API and any timing logs, work out what people wait for and where the time goes, and come back with what you found and the two or three changes that fit, with what each risks and what measuring them would take. Describe the changes; don't make them yet (ground rule 4). Close by saying, in one plain sentence, that timing them spends real API money, with the expected cost, and asking for approval. If no code calls the Claude API, say so and ask which code they mean. |
| said "make it faster", in whatever words | The same, except that they asked for changes: make them, as ground rule 4 says, rather than asking whether to. A change that costs money is proposed with its price, not written in, until the user has chosen a cost limit that covers it. |
| named a change or an idea ("try caching and a smaller model") | That is the scope. Read those entries in `shared/latency-optimization/levers.md`, fetch their pages, say in a sentence or two whether each fits this code and what it can break, and go to "Try one change". Use the metric, percentile and numbers they gave. Mention another lever only where the time is somewhere their idea can't reach, or where their idea costs money and changes that add no cost move the same term: once, after theirs. |
| asked a question ("is fast mode worth it for us?", "we already stream and cache, what's left?") | Answer it for this code: the lever's entry, its fetched page, and what the code or logs show. The first sentence says whether it's likely worth measuring here, and why - not a verdict on something unmeasured. Put cost beside gain. After the answer, in a sentence, name at most two other changes: for a lever that costs money, ones that add no cost and move the same term (for fast mode, fewer output tokens), so that the paid one isn't the only answer; where the time is mostly somewhere their question doesn't reach, ones that reach it. For "what's left?", the other changes are the answer: list those that fit, a line each, ending with any paid lever that fits, marked as costing more. Don't re-teach what they already do, but check from the code or logs that it works (cache reads above zero, say) before looking past it. Change nothing, and start no workflow. Close with one offer to measure it, with a price; the cost-limit question comes with that offer, only if they take it. |
| wants documentation or options only ("just list the levers", "links are all I need") | Give exactly that: the options that fit their workload, usually a handful, a line each with what it risks, from "Workload shape -> lever"; or the links from `shared/live-sources.md` for the levers that fit, the **Reduce Latency** row first, with a few words each, leaving out any whose page doesn't load. No assumptions block, no questions, no edits, no runs, no plan, no closing offer. Then stop. |
| said to go on without them ("find what you can, I'm out for two hours, keep it under fifty dollars") | Ask nothing: nobody is there. A budget they named is consent up to that budget, and a time they named is a limit too. Say briefly what you'll do, which credential variable and base URL the runs use, and what they'll find. Assumptions go in the report; changes follow ground rule 4. **With an eval**, run the measured search, cut to fit (`shared/latency-optimization/search.md`, "Price it, and hold back the final re-run"): a small budget buys directions with rough sizes, so say so. **With a budget and no eval**, spend it timing the changes most likely to matter, plus the cheapest quality check the project allows (old and new outputs side by side on a sample of real inputs); label every result "quality not checked", and report directions, not wins. **With no budget**, do everything unbilled and leave the paid part as one step ready to approve. A budget for measuring is not a cost limit per task: unless they named one or said speed at any price, the limit is no extra cost ("What to ask, and when" says what that lets in; for a search, `shared/latency-optimization/search.md`, "Agree the plan"). |
| gave a target ("p90 under 10 s") | Take the metric and percentile from their words, check that the data can show that percentile (`shared/latency-optimization/measuring.md`, "Percentiles and how many tasks they need"), and start from the changes that move it. Say plainly whether each result meets it; when one does, whether to go further is their call. |
| has no eval | Say so once, plainly, and offer `/claude-api build-eval` once; on a yes, read `shared/evals/build-eval.md` and carry on with it in this session. The profile, the options and proposed diffs don't need one. List first the options least likely to change the answers (none is safe unchecked), and mark the ones that most need a quality check. Ground rule 1 holds: nothing is called a win, and no seconds are quoted as a gain unless measured. If they can't build one now, suggest the cheapest check they would accept (old and new outputs side by side, say) and respect the answer. Whether to ship an unchecked change is their decision: make the diff if they ask, and the "quality not checked" label travels with the diff, the report and any commit message. |
| runs traffic nobody waits on | Say so, and point to `cost-optimize` and the **Batch Processing** row. |
| asks whether the prompt itself can be shorter or cleaner | Answer for this code first: what the prompt holds, what could go, and which part of the wait a shorter prompt moves (the Input tokens entry in `shared/latency-optimization/levers.md`). Where the prompt text itself is the lever, run the `prompt-audit` subcommand (`shared/prompt-audit.md`) on that prompt as part of this answer: its pattern tables and keep list are the reference for instructions that are dated, repeated or contradict each other. Read only and ask nothing: none of its billed checks, and not its full report or diff. Fold its findings into the answer briefly - where, which pattern, what you'd do - and describe each edit like any other change here: a proposal until ground rule 1 is met. |
| has settled the model and effort and wants to work on prompt wording | Answer for this code first: where wording can shorten the wait, and where it can't (the Output tokens entry in `shared/latency-optimization/levers.md`). Then offer `/claude-api hillclimb` (goal "Cut latency") once: it tries wordings against the project's eval. On a yes, read `shared/evals/eval-hillclimb.md` and carry on with it in this session. With no runnable eval, the "has no eval" row comes first. |
| says caching isn't working, or suspects the code changes earlier turns | Read the loop and say what you find: whether a cache breakpoint is set, and whether anything edits, trims or reorders earlier messages, `system` or `tools` between calls. If nothing does, say so. If something does, say where, and offer `/claude-api preserved-thinking-migration` once. On a yes, read `shared/preserved-thinking-migration.md` and carry on with it in this session. |

## What to ask, and when

**Up front: restrictions, and little else.** Beyond the restrictions questions, a first reply carries none or one decision, counting each thing the user has to decide and not each numbered item, and only what the request and the repository leave open. It goes last, after what you found, and no reading, fetching or profiling waits on it: state the default and start. Money is the exception: the default for a spend is always "nothing billed". An offer to measure is a plain sentence. Now and then, ask which workload they mean.

**Ask about restrictions once, as multiple choice.** After the findings in the first reply, make one `AskUserQuestion` call with up to four questions. A request to approve a spend comes after the answers, priced on them, and ends the turn: printed ahead of the call, it never gets a reply.

Use these questions and options as written, with the first option labelled "(Default)":

- **Can cost per task go up?** *No extra cost*: Total cost per task stays at or below today's. Paid options count only if savings elsewhere cover them. *Up to double today's cost*: Total cost per task stays within twice today's. *No cost limit*: Latency is the priority, whatever it costs per task.
- **How much can quality drop?** *No drop*: Tests every change that fits. Only keeps those that score at least as well as today on your eval, allowing for normal run-to-run noise. *Allow a quality drop*: Also keeps faster changes that score lower, as a smaller model or lower effort might. Reports each one's score and time beside today's. You pick what to apply. With no eval, skip this question and say instead: "No eval, so quality can't be checked. I'll label results 'quality not checked'."
- **Which latency metric matters most?** *Time to last token, TTLT*: How long until the full task is finished, including every model call and tool run. *Time to first output, TTFT*: How long until the first text or tool call appears, after any thinking. Best when someone watches it stream. Put the one that fits this application first; the second is this guide's time to first visible output.
- **Which requests?** *Typical, p50*: The middle request: half are faster, half slower. *Slow, p90*: The slowest 1 in 10. *Slowest, p99*: The slowest 1 in 100. Needs many tasks to measure reliably.

Leave out any question the request already answers, and any the code settles beyond doubt. A user can state a numeric target or anything off limits in the free-text answer. Don't ask if the user wants documentation only or has gone away. If they asked a question, including "what can I do?", answer it first and in full, and ask only once they want something measured or changed; where the tool isn't available, state the defaults and carry on.

**What "no extra cost" means.** The limit applies to total cost per task, not to each change. A paid lever may be tried under it when it is paired with savings that could bring the total back to today's cost or lower, such as a smaller model or fewer output tokens. Try only the most promising pairings, inside the approved testing budget. A pairing counts only if its measured total stays within the limit and quality holds. Otherwise, describe the lever with its price.

**When limits conflict.** If little can be gained within the user's limits, or a target can't be met within them, say so plainly and show what relaxing each limit would buy, measured where the budget allowed it and otherwise labeled an estimate. Never relax a limit on your own: that is the user's call.

**When an answer doesn't fit the data.** Use the user's choice, and say plainly what can and can't be shown: a p99 from a few dozen tasks is only a hint, and first-output timing means little in an app that doesn't stream until it does.

**Defaults, stated as assumptions.** The wait that usually matters, by kind of application:

| Kind of application | The wait that usually matters |
|---|---|
| A chat or agent whose user wants the finished result | The whole task's time |
| A voice turn, or a chat that streams | Time to first visible output (for voice, the first text: a tool call isn't speech) |
| A machine caller with a deadline | The whole call at a high percentile, against the deadline |
| A job with a finish time | The whole job's wall-clock time at production's concurrency |

The rest: the typical wait (the median) and no target, unless they spoke of slow outliers, a deadline or a target.

The two tables below list moments, not a questionnaire: most conversations reach two or three of them.

**Ask, because it needs their yes:**

| When | Ask | If unanswered |
|---|---|---|
| Before the first billed run | Timing changes spends real API money: state the expected cost (from the logs' or the code's token counts and the fetched **Pricing** row; "estimated" is an acceptable first answer) and get the user's approval before running it. Offer this in one plain sentence at the end of the reply, not as a menu or a clickable question. If they approve, recommend the cheapest run that can answer the question and state in one line what will run, how many requests, roughly how long, and the credential variable and base URL it will use, checked against the application's own config or code, since the shell may hold Claude Code's own. A user who already named a budget gets only that line. For several runs, get one budget approved, not a yes per run. An unattended user gets the same details in the plan you state before they leave, and if the code doesn't settle which credential and base URL the application uses, that run doesn't happen. If the user declines the spend, carry on with estimates. | Nothing billed |
| When a lever that costs money is about to be measured (fast mode, pre-warming, a longer cache duration, keep-alives, hedged requests, concurrent subagents, a larger model or a higher effort level) | The cost question above, if it is still unanswered, with today's cost per task and what the lever would add, from its fetched page. If its limit is already set, ask nothing more: say whether the lever fits, with its price. | No extra cost. Paid levers are still described with their price, as "above your cost limit" (where the limit is this default and not theirs, the label says so), not dropped |
| At the end, with the numbers | Which result to apply | Nothing applied |

**State as an assumption and carry on; ask only if the code makes it doubtful:**

| What | Assume |
|---|---|
| Anything that looks owned or pinned (a prompt someone owns, a model pinned by contract) | Left as it is, and named with the first change you propose |
| The quality bar, when a change that can alter answers is about to be judged | The answer to the quality question; unanswered, its default: no worse than today, within the noise. Where a drop is allowed, the floor is a number the user gave, else the eval's passing score |
| The worst acceptable value of a second wait they watch (the first visible output, say, while the whole task is being shortened), when a candidate moves it the wrong way | No worse than today |
| How often to check in, when the work will run longer than one round | Until done |

**Fetching.** Fetch a lever's row in `shared/live-sources.md` before stating its availability, a parameter, a limit or a price, and the **Pricing** row before any dollar figure. Fetch the pages you need in one batch, alongside reading the code, not one at a time. A bare list of options states none of these, so it needs no fetch; a list of links checks only that each page loads. If a fetch fails, say so. Where the lever's entry names another file of this skill for those facts (`shared/prompt-caching.md`, say), use it and label its facts "cached, not verified". Otherwise state no figures: size the change as largest / medium / small. When the user is exploring, asks what's left, or wants a search, also scan for levers newer than this guide (`shared/latency-optimization/levers.md`, "Levers this file doesn't name").

## Find where the time goes

Three sources, cheapest first:

- **The application's own timing logs, unbilled**: per-call timestamps and `usage` objects, rolled up per task. If the repository shows none, say in one line that the user can share logs for real numbers, as an aside rather than a question, and don't wait for it; timing code you add goes in the eval's runner, or behind a flag where the app has no logging of its own. How to read them: `shared/latency-optimization/measuring.md`, "Reading a profile through the equation".
- **The code, unbilled too**, and the only source for the structural facts no log shows. Read the request-building code and the agent loop for what each call sends and whether it is cached, how many calls a task makes and what happens between them, what the model writes (thinking included), and what the user sees meanwhile. The left column of "Workload shape -> lever" is the checklist.
- **A timed baseline run, billed**, so it waits for a yes.

**Offer streaming where it fits.** If the code doesn't stream and someone watches the response arrive, offer streaming among the changes you propose, saying that it shortens the wait people feel more than the total time. Don't raise it for a caller nobody watches.

**Keep different kinds of traffic apart.** Where the code has more than one, such as an interactive path and a nightly job, profile, rank and report each separately: one blended number misleads. With one kind, say nothing about this.

**Name the largest term of the equation, with the evidence.** An estimate must not look like a measurement: seconds come only from timing; otherwise size a change as largest / medium / small (`shared/latency-optimization/measuring.md`, "Sizing a change before measuring it").

**Where the complaint is slow outliers, first find out why the slow tasks are slow**: the typical wait and the slow tail respond to different levers (`shared/latency-optimization/measuring.md`, "Match the change to the percentile").

## Workload shape -> lever

Most levers won't earn a place on a given workload: a short list with reasons beats a complete one, and the user's own interest is reason enough to put a lever on it or leave one off. A paid lever that fits keeps its line, marked as costing more, with its price wherever prices are being stated (from the fetched **Pricing** row): hidden is as wrong as pushed. Each name in brackets begins a heading in `shared/latency-optimization/levers.md`.

| Where the wait is | Reach for | Skip it or watch out when |
|---|---|---|
| A long prompt read again on every call | Prompt caching, static content first (Prompt caching); then trim or defer what the task doesn't use (Input tokens) | On a short prompt the gain in seconds can be too small to see, even where the cost saving is large; anything dynamic above the breakpoint reads cold |
| The first request after a quiet spell | Pre-warming, a longer cache duration, keep-alives (Prompt caching) | All three are billed; steady traffic or a short prefix gains nothing |
| Many model calls in one loop | Prefetch what the application already knows, return more per call, move steps to code, programmatic tool calling (Agent-loop efficiency) | A prefetch can delay the first visible output; bigger pages add input tokens |
| A long, growing conversation uploaded again on every call | Message threads, on top of caching (Message threads) | One-call tasks; code that rewrites history; a workload that needs context editing or compaction |
| Time between calls: slow tools | Run independent read-only calls concurrently, start them as they finish streaming, cache repeats, add timeouts (Agent-loop efficiency); for a custom tool that takes minutes, async tools (`shared/async-tools.md`) | Tools with side effects or an order (with async tools, read "Handle tool output safely" in that file); near-instant tools |
| Independent subtasks run one after another | Subagents side by side, each with its own model and effort (Agent-loop efficiency) | Each reads its own context, so cost can rise; requests sent together don't share a cache |
| Long visible output | An output shape, structured outputs, no commentary between tool calls (Output tokens); then faster output, which costs more (Fast mode) or changes the model (Model selection) | A shape can cut content the task needs; in an agent, shorter replies change what happens next |
| Thinking is most of the output | Lower effort, per message where turns differ (Effort); no thinking at all, as the steepest trade (Thinking off) | A direct capability trade; check both the typical wait and the slow tail |
| Silence before the first visible output | Streaming, the thinking display, a status line or a spoken holding phrase (What the user sees while waiting); no thinking up front (Thinking off) | They change how long the wait feels more than how long it is; a display setting can delay the first text |
| A model larger than the task needs | Model and effort, swept together on the eval (Model selection, Effort) | A faster model isn't automatically a faster task; moving is a migration |
| A few tasks far slower than the rest | Find out why first ("Find where the time goes"): limits and signals for long work, hedged requests for variance, retry settings, rate-limit headroom and compaction off the user's path for stalls (Limits, retries and hedges) | A stop that fires costs an answer; a hedge adds a second attempt's cost for each task that reaches the deadline |
| A job that must finish sooner | Independent tasks run concurrently, several items per request (Agent-loop efficiency) | Rate limits become the bound; packing changes what the model reads |
| Nobody is waiting | Not this workflow: `cost-optimize` and the **Batch Processing** row | |

## Try one change

- **Read its entry and fetch its page** (ground rule 5).
- **Pick the cheapest route that can see it**: the whole eval for anything that changes what the model sees or writes across a task; one request shape, with the probe, for caching, a shorter prompt or a per-call setting; the logs for changes that act on the shape of traffic; a count on recorded runs for a limit (`shared/latency-optimization/measuring.md`, "The cheapest route that can see a change"). A timing says nothing about quality, so a change timed on one request still meets the eval before it is called a win.
- **Run the current setup and the changed one in the same run**, on the same tasks, interleaved, from a client that sees what production sees, with the cache warm (`shared/latency-optimization/measuring.md`, "Comparing two versions").
- **Enough repeats to see the noise.** On the eval, run the current setup twice: the gap between its two runs is the noise. A difference inside it is "can't tell", which isn't "no change". Where the budget can't hold that on the whole eval, use a slice of it, and call the result a direction, not a number.
- **Report before and after, as ground rule 6 says**, with how many tasks and runs stand behind them. One run is indicative, and say so.
- **Several changes:** each alone against the current setup, then the ones that helped together, since effects don't simply add. If many levers compete, or model and effort are in play, offer `shared/latency-optimization/search.md`.

## What to hand back

Match the form to the request: a paragraph for a question, links for links, a short before-and-after for one change, a report file for anything with tables.

**Whenever a lever that costs money was measured, lead with two results side by side**: the best at no more than today's cost, and the best within the user's cost limit. Each shows seconds, quality, cost per task and how many runs stand behind it, and under each, what every kept change contributes: its own measured ratio where each change was measured alone, labeled so; after a search, how the result moves when that change alone is removed. No billed run is made just to fill in the report. The first shows what the changes give with no money added; the gap between the two is what the extra dollars buy. Where one configuration is both, say so; where a target was given, say whether each result meets it. Recommend one and say what would change the choice; the user decides.

**Report skeleton** (section order - keep the rest flexible):

- **Today's speed** - from logs, or "not measured yet"; a timed run measures it beside each change
- **Results**
- **What was assumed** - scope, the wait and percentile, quality bar, cost limit, platform, where and when the baseline was measured, pages opened and when
- **Where the time goes**
- **What was tried** - the options looked at, and what happened with each
- **What's left, and the next step**

**Changes come as one diff per change**, so each change's effect can be told apart, each tagged *measured* (timed, and checked on the eval) / *proposed* / *quality not checked* (timed at most), and committed only on the user's word.

## Failure modes to avoid

These are the ways latency work tends to go wrong. You have latitude in how you run the process above; you do not have latitude to fall into these.

- **Interrogating.** Asking what the request or the code already answers, asking everything up front, or packing several decisions into one numbered item.
- **Offering a default, then waiting for an answer.** If a default is good enough to offer, act on it: no reading, fetching or profiling waits on a reply. Only a spend waits.
- **Running the whole procedure at someone who asked one question or brought one idea**, or steering them off it. Answer the question; try their idea first, and if the time is somewhere it can't reach, show that with a number.
- **Narrating the machinery.** Step names, file names, or this guide's working words in the chat.
- **Calling a change free or safe.** "Adds no cost" is about dollars, not about answers (ground rule 1). Say "least likely to change the answers", and what would check it.
- **Leading with the paid lever.** A faster, dearer configuration reported without the no-extra-cost result beside it hides what the other changes did.
- **Hiding what wasn't tried**, or padding the list with what doesn't matter. Report the handful of things that bear on the decision, and say what is untested.

## Sources and live references

Each lever's page is the `shared/live-sources.md` row named in its entry in `shared/latency-optimization/levers.md`.

The published cookbook: [Latency optimization on the Claude API](https://platform.claude.com/cookbook/latency-optimization-latency-optimization).
