# Latency Levers - What Each One Moves, and What It Risks

> **Reference for `shared/latency-optimization.md`**: one entry per lever. Read it when the guide sends you here, and go straight to the heading you need.

---

## How to use an entry

**Fetch a lever's row before proposing it** (the rows are in `shared/live-sources.md`): availability, parameters, headers, limits and prices are left to the page on purpose. A bare list of options states none of these, so it needs no fetch; a list of links checks only that each page loads. If a fetch fails, say so. Where the lever's entry names another file of this skill for those facts (`shared/prompt-caching.md`, say), use it and label its facts "cached, not verified". Otherwise state no figures: size the change as largest / medium / small.

**The expectations below give the direction of each effect, not its size**: seconds depend on the model, the workload, traffic load, time of day and the network. Where a page's general advice and a method here point different ways, say so and let the eval decide.

**The levers come in three kinds, by what they risk**, and where neither the user's request nor the profile sets an order, test them in this order: **request and display settings** (caching, streaming and thinking display), which aim to shorten the wait, or the part of it anyone sees, without changing what the model can do; **loop and output changes** (input tokens, the agent loop, output tokens), which change what the model sees or writes; and **tradeoffs** (fast mode, effort, model choice, thinking off, limits on the longest task), which exchange dollars, capability or answers for seconds. No kind skips the eval. How each is timed: `shared/latency-optimization/measuring.md`, "The cheapest route that can see a change".

## Input tokens - give the model less to read

Every uncached input token adds to TTFT, on every call that sends it. Where the wait that matters is a first-token one, trimming the prompt is a latency lever; where it is the whole task, most of the time usually goes to writing output, and a shorter prompt mostly saves cost.

- **Trim it.** Remove the parts of the prompt the task doesn't use. For instructions, skills and tool descriptions written for older models, run the `prompt-audit` subcommand (`shared/prompt-audit.md`); it can lengthen an under-described tool, so time its diff like any other. Send images at the resolution the task needs (the **Vision** row). In a long conversation, context editing (the **Context Editing** row) clears older content on the server; each clear restarts the cache at that point, so clear enough at once to make each restart worth it, and check recall on the eval.
  - Context editing with a message thread: read the Message threads entry first.
- **Defer it.** Tool search (the **Tool Search** row) keeps deferred tool definitions out of the model's context until it loads the ones it needs; skills do the same for instructions (the **Skills** row under Tools).
- **Make access efficient.** A tool that returns the page or the fields a task needs keeps the rest of a long document out of the context; for tabular data, code execution (the **Code Execution** row) lets the model query a file in a sandbox.

Each of these can add a call, or tokens elsewhere, and the model may spend turns fetching what it previously read inline, so let the eval decide which to keep. They edit `system` or `tools`, so make them between conversations (next entry).

## Prompt caching and an append-only prefix

For design and placement, read `shared/prompt-caching.md` and follow its workflow, and fetch the **Prompt Caching** row for current durations, limits and prices; do not improvise `cache_control` markers. What matters for latency:

- **A cache read skips reprocessing the prefix, so TTFT drops on every call that reads it.** The time saved grows with the part of the prompt that is cached: on a short prompt it can be too small to measure even where the cost saving is large, and on a long one it can be large. Where the seconds don't move, it is not a latency lever for this workload, and whether to keep it for cost is `cost-optimize`'s call.
- **Static content first, then whatever varies.** The move changes the prompt, so check it on the eval.
- **Pre-warm only where the first request after a quiet spell is user-visible** (`shared/prompt-caching.md` § Pre-warming the cache). A longer cache duration and keep-alives serve the same gap (`shared/prompt-caching.md` § Choosing the TTL). All three are billed: list the cost beside the seconds saved.
- **Hold the configuration steady, and keep history append-only**: a change to the model, the tools or a request setting, or an edit to anything already sent, can restart the cache (`shared/prompt-caching.md` § Invalidation hierarchy). Use the append-only forms instead - a mid-conversation system message (the **Mid-conversation System Messages** row) rather than rewriting `system`, per-message effort rather than a top-level change. Where history has to shrink, context editing or server-side compaction restarts the cache only when it clears or summarizes, where client-side trimming on every turn restarts it every turn. If the code edits history, offer the `preserved-thinking-migration` subcommand (`shared/preserved-thinking-migration.md`; which edits the API checks: the **Preserved Thinking** row).
- **Verify from usage, not code review** (`shared/prompt-caching.md` § Verifying cache hits); where cache reads drop for no visible cause, the **Cache Diagnostics** row shows what changed.

## Message threads - stop re-sending the conversation

Caching spares the model from re-reading the prefix, but every call still uploads the whole conversation, and the API handles all of it again before the model starts. A message thread lets each call after a conversation's first send only its new messages. For the request shapes, the fields a thread holds fixed, what it doesn't support, its errors and the SDK helper, read `shared/message-threads.md` and fetch the **Message Threads** row; do not improvise the `thread` field. Retention is the user's decision, so link that part of the page beside the proposal. What matters for latency:

- **It may already be on.** An SDK helper or tool runner can add `thread` itself (the page says which do), so look at a request as sent, not only at the code.
- **It moves TTFT as the client sees it, on every call after a conversation's first.** The model still reads the whole conversation and a thread caches nothing, so measure it on top of caching, not instead of it.
- **It suits many calls over one growing, append-only history**, with gaps between calls (tool time and the user's pauses included) shorter than a thread lasts, and something heavy to leave out: a long accumulated prompt, large payloads, a slow uplink. It can't move a one-call task, a wait measured on a task's first call, or code that rebuilds history. On short prompts expect "can't tell".
- **It holds part of the request fixed**, so it clashes with a lever that changes a setting mid-conversation (a model router, a top-level change of effort or thinking, an edit to `system` or `tools`) or sends one call twice (a hedged request, a client retry). Check every lever in play against the page's field rules and its unsupported features.
- **Where it excludes a lever the workload needs** (context editing and compaction are for the same long conversations), measure the two as alternatives; in a search they are alternative combinations. What the page offers in that lever's place changes what the model reads, so check recall on the eval again.
- **It can fail silently.** When a continue can't go on, the whole conversation is sent again, which is slower than no thread at all, and an SDK helper may do that, or drop the thread, with no error reaching the code. Count the large requests after a conversation's first, from request bytes, and report the count beside every timing.
- **Measure whole conversations**, on the eval or in the application's own timing, with caching on in both versions; the probe can't, since each continue needs the last response's ID. A session can't see an organization's settings, so first confirm from a second request's bytes that the API accepted `thread`. Start the clock before the request is sent and measure over production's uplink, or the timing misses the very thing the lever removes. Read TTFT over the calls after the first, failed continues and retries counted in, with request bytes per call beside it: bytes vary far less than seconds.

## Agent-loop efficiency - fewer calls, and calls that overlap

For a multi-turn agent the dominant term is often the number of calls: each call pays its own TTFT.

- **Prefetch what the application already knows.** When the first tool calls of a task are predictable, run them before the first model call and put the results in the first user turn. Measure both the typical wait and the slow tail. It adds input tokens to the calls that remain, and the first call may then think before its first output, so check time to first visible output too if anyone waits on it.
- **Return more per call.** Bigger pages, or tools that accept several IDs at once, let a heavy task finish in fewer calls. Balance this against input tokens and context growth.
- **For a job whose finish time matters: run independent tasks concurrently, and pack several items into one request** where the task allows. The job's time is then bounded by rate limits (the **Rate Limits** row). Packing changes what the model reads, so quality per item is checked on the eval.
- **Execute parallel tool calls concurrently, and return them together.** Where the model calls several independent tools in one response (the **Parallel Tool Use** row), the latency only disappears if the application runs those calls concurrently rather than in a loop, and returns every result in a single user message, before any text. Check that the code doesn't disable parallel calls. Tools with side effects or ordering requirements may need to stay sequential.
- **Start read-only tools as their calls finish streaming.** In a streamed response each tool call ends with its own `content_block_stop` event, so the loop can start an independent, read-only tool then rather than after the whole response - a deliberate exception to SKILL.md's rule of checking the stop reason before running a tool, which is why it is limited to read-only tools. Validate the parsed input against the tool's schema first, and discard the result if the response then ends with any stop reason but `tool_use` (SKILL.md -> Defaults).
- **Run independent subtasks concurrently, as subagents.** Run each piece as a separate request with its own context that returns only its finding; the task then waits for the slowest piece rather than the sum. The subagents' model and effort are a separate choice from the main agent's: match them to the subtask, and judge on the whole task's seconds, quality and cost rather than the subagent's own. Subagents can add cost, since each reads its own context, and the user's cost limit applies to the whole configuration, main agent and subagents together. Requests sent at the same moment don't share a cache (`shared/prompt-caching.md` § Concurrent-request timing).
- **Take steps off the model that don't need it.** A format conversion, a lookup by key, or arithmetic the application can do needs no model call. Where a run of tool calls needs no reasoning in between, programmatic tool calling (the **Programmatic Tool Calling** row) lets the model write one script that makes them all, so the model isn't sampled again until it finishes. It has a fixed overhead, so a job of a few small calls, or one where each call depends on reading the last result, gains little.
- **Make slow tools faster.** Cache results of repeated lookups, add timeouts, and move slow tools off the critical path where the task allows. With async tools, the application answers a slow custom tool's call right away, and Claude keeps working while the tool runs (`shared/async-tools.md`).
- **Long sessions: take compaction off the user's path.** Compaction (the **Compaction** row) replaces older turns with a summary the model writes on the server, and writing the summary is itself a generation, so the main lever is *which turn waits for it*. At a token threshold, the request that crosses it writes the summary first. Where the page offers an on-demand form, a separate request sent in the background, while there is still room, returns the summary and no turn waits. Compaction changes what the model sees, so check recall on the eval.
  - Compaction with a message thread: read the Message threads entry first.

## Output tokens - less to wait for

The model writes output tokens one at a time, so every token it doesn't write - thinking included - comes off the time to finish.

- **Specify the output shape**, ideally with an example, and the model stops narrating its way to the answer. For an agent, a tool the model calls to submit its final answer, whose schema is the output, is the tightest shape. Put what the user acts on first, so the early tokens are useful. A shape can also cut content the task needs, so validate it on the eval. In a multi-turn agent, shorter replies change what the user sees, and so can change what happens next: measure that on an eval whose user turns respond to the replies.
- **Enforce the shape with structured outputs** where a free-text answer would come with a preamble or need parsing (the **Structured Outputs** row). A new or changed schema pays a one-time wait while it compiles, and a compiled schema stays cached only for a while after its last use, so keep schemas and the tool set stable and don't generate schemas per request; changing the format mid-conversation also invalidates the prompt cache.
- **No commentary between tool calls.** Where nobody reads the text an agent writes between tool calls, an instruction not to write it is a candidate to test. It can cost quality, since commentary can help keep the model on track on long tasks. On models that write progress updates (the **Thinking** row lists them) those notes come back as thinking blocks, so read the target model's section in `shared/model-migration.md` first.
- **Reasoning requested in the reply** - "show your thinking", or a reasoning field in the output - adds output tokens and, on some models, risks a refusal; `prompt-audit` has the row and the replacement.

## Fast mode - faster output for dollars

Fast mode (the `speed` field on a request) is the first of the tradeoffs because it runs the same model, so it buys speed with dollars rather than capability. Fetch the **Fast Mode** row before proposing it. Read from the page what it speeds up; how it is rate-limited and whether fast and standard speed share cached prefixes (if they don't, a fallback to standard speed on a 429 is also a cold cache, so plan for 429s); what the price multiplier applies to; and what it can't be combined with.

Measure it on your own workload. Its cost counts against the user's cost limit, and wherever it is reported, what the changes that add no cost give on their own is shown beside it. In an answer to a question about it, name in one sentence the changes that add no cost and move the same term (fewer output tokens, through an output shape or a lower effort level, which need the eval as much as it does), so that the paid lever isn't the only answer.

## Effort - how much the model works

Effort sets how many tokens the model spends - thinking, text and tool calls, in proportions that differ by model - and in a loop it usually changes the number of calls too. A lower level trades some capability for fewer tokens, which shortens each call and leaves output speed about where it was. Sweep on the eval (mechanics: `shared/cost-optimization.md` § Effort and budgets); for seconds, interleave the levels in time rather than finishing one level before starting the next (`shared/latency-optimization/measuring.md`, "Comparing two versions").

- **Sweep only the levels the model accepts** with the `thinking` setting the code sends, above the default as well as below (the **Effort Parameter** row; SKILL.md -> Thinking & Effort). A higher level is a lever that costs money: what it adds per task counts against the user's cost limit. Defaults differ between models, so set effort explicitly.
- **Vary effort between user turns without breaking the cache.** When some turns of a conversation are routine and some hard, raise effort only for the turns that need it, with the per-message form, which keeps the cached prefix. Something has to decide which turns are hard: the task type where the application knows it, or a classifier, whose own wait and mistakes count. When a change takes effect and its restrictions: the **Per-message Effort** row.

## Model selection - a different speed, a different ceiling

Take the candidates from the fetched lineup (the **Models Overview** row), above the current model as well as below. A smaller model usually has a shorter TTFT and a higher output speed, but **a faster model isn't automatically a faster task**: one that writes several times as many tokens or takes more calls can give the speed back, one that thinks before its first output gives a later first visible output even with a shorter TTFT, and a more capable one sometimes finishes in fewer turns. So compare candidates in seconds per completed task, on the eval, with output tokens per task beside them. A larger model is a lever that costs money: what it adds per task counts against the user's cost limit.

- **Choose the model per conversation, not within it.** Different kinds of traffic can run different models. A router that switches models inside one conversation starts the cache over and, for many pairs of models, drops the earlier model's thinking (`shared/preserved-thinking-migration/causes.md` § Switching models mid-conversation); change effort within a conversation instead.
- **It is a migration.** Before timing a candidate, apply that model's breaking changes from `shared/model-migration.md` in a test runner or behind a flag, so it runs as it would ship; the full `migrate` workflow is for the model the user then moves to.

## Thinking off - the steepest capability trade

Some models accept a setting that turns thinking off, or turns off up-front thinking, at some effort levels; others reject it (the **Thinking** row; SKILL.md -> Thinking & Effort). Turning thinking off removes the thinking tokens, so it usually shortens the task - but it can cost a large share of quality, and some models move reasoning into the visible reply, so watch output tokens too. Turning off only up-front thinking is a lever on time to first visible output: it helps only where replies would open with a long think, and it can cost quality too. These settings may not combine with per-message effort (the **Per-message Effort** row's page says which).

## Limits, retries and hedges - bounding the slowest tasks

The levers above shorten the typical task and its p90, but none of them bounds the slowest tasks (p99). Which lever here fits depends on why the slow tasks are slow, so find that out first (`shared/latency-optimization/measuring.md`, "Match the change to the percentile").

Limits come in two kinds: a **stop** is enforced from outside the model, by the code or the API, and the model can't see it; a **signal** is a count the model can see and pace itself to, and nothing enforces it.

| Counts | Stop | Signal |
|---|---|---|
| Tokens | `max_tokens` (one response, by the API) | A task budget (across the loop) |
| Calls | A cap on calls per task (by the code) | A last-call message |
| Seconds | A task timeout (by the code) | The elapsed time shown to the model |

The two kinds work best together: a stop alone ends the task with no answer, and a signal alone doesn't hold when a call stalls. Pick the limit that matches the problem: seconds when a user is waiting, calls when loops are the risk, and tokens when replies run long. Set each above what healthy tasks need, first count how many recorded tasks it would have ended and how many of those were answered right, and check the eval, since pressure to finish can cost quality and a stop that fires costs an answer. A stop set there rarely moves p50 or p90; it is judged on the worst case. Before any signal the model sees, read the target model's section in `shared/model-migration.md`: some models read harness text inside or straight after a tool result as a possible prompt injection.

- `max_tokens` **is a backstop, not a tuning knob.** With thinking on it covers thinking and tool calls as well as text, so a low cap can end a request before any answer is written (the full rule: `shared/cost-optimization.md` § Output tokens). Where the **Reduce Latency** row's page suggests it as an output limit, use it only as this backstop.
- **A task budget** is one allowance shared by every request in the loop, which the model sees counting down (the **Task Budgets** row; how to set it: `shared/cost-optimization.md` § Effort and budgets). It limits seconds only indirectly, one that's too tight can make the model stop early or scale the task down, and a mid-task change invalidates the cache. It suits unattended loops.
- **A cap on calls, with a last-call message before it.** A cap is a crude stop for a loop that never finishes; tell the model on the turn before it that its next call is its last, so it answers rather than being cut off. Place it the way the clock is placed (next bullet): as a new message, or, in the in-message form, at the end of each of that turn's tool results.
- **Tell the model that time matters, and show it the elapsed time.** These two prompt changes aim at the typical task, not only the tail. The recipe, placement and measured effect are on the **Cost Optimization** row's page; where your placement differs from the one the page measured, its figures don't carry over. Show the elapsed time, against any limit, appended after the newest user message, never by rewriting earlier content, so the cached prefix still matches. The preferred form is a new message, a mid-conversation system message where the model accepts one (the **Mid-conversation System Messages** row); otherwise use the page's in-message form, at the end of the newest user message, and leave each earlier clock as sent.
- **Client timeouts, retries and rate-limit headroom.** Check the SDK's timeout and retry settings against the latency target (SKILL.md -> Other API Surfaces, Client config; the **Errors** row for what is retried), and keep rate-limit headroom (the **Rate Limits** row) so 429 retries don't become the tail.
- **Hedged requests** - a second attempt started at a deadline, keeping whichever finishes first. It is expected to help mainly where slow tasks come from sampling variance or stalls, since where they are slow because they are long the second attempt is long too. Each task that reaches the deadline pays for a second attempt (less if the slower one is cancelled), so the extra cost grows with the share of tasks that reach it. Use it only for operations safe to run twice.

## What the user sees while waiting - streaming and thinking display

These levers change how long the wait feels more than how long it is. Measure them on the time until the user first sees anything, keep time to first text and time to finish beside it, since a display setting can make the answer itself arrive later, and run the eval as for any other lever.

- **Streaming user-facing requests** (the **Streaming** row). It lets the reader start at the first visible output instead of the last.
- **Fill the thinking phase.** When the model thinks first, a streamed response can open with seconds of nothing. The `display` field on the thinking configuration decides what streams meanwhile: nothing readable, which can start the final text sooner (the thinking still runs in full; what can start sooner is the text after it); a readable summary, for a chat UI (on some models it arrives only when thinking ends, and fills none of the wait); or the short progress notes some models write between tool calls, for an agent UI (values, models and defaults: the **Thinking** row). A status line naming the current tool, or in a voice product a short spoken holding phrase when a tool call starts, fills the same gap from the application's side.
- **Act on long tool inputs as they stream.** With eager input streaming (the **Fine-grained Tool Streaming** row) on user-defined tools, an application can show a long input while the model is still writing it. The input can arrive as invalid JSON, so follow the rule in SKILL.md -> Defaults before running the tool. Keep anything shown early to actions that can be undone.

## Levers this file doesn't name

When the user is exploring, asks what's left, or wants a search, fetch the **Release Notes** row and the **Features Overview** row and scan them (in the release notes, the entries dated since the model the code runs now was released) for any feature, model or setting that isn't here and could mean fewer calls, a shorter TTFT, fewer output tokens, faster output, or less time outside the model. Both pages are long: use the web fetch tool with the row's lookup text, or save the page to a file and search it, rather than reading it whole into the conversation. Treat a find as a candidate like any other: read its own page, place it among the three kinds ("How to use an entry") by what it changes, and hold it to the same eval rule. Say what was scanned: which pages, and the span of dates actually read.
