# The Measured Search - Many Changes Weighed on an Eval

> **The measured search for `shared/latency-optimization.md`.** It assumes three things: the project has an eval that covers this workload, the user wants many changes weighed against each other, and they have approved a budget or are about to ("Agree the plan"). Without all three, go back to the guide's "Try one change". The guide's ground rules and its "Talking to the user" note apply here unchanged.

---

## The search in brief

A full cross of every lever with every other is unaffordable on any real eval, so the search goes in stages. Per workload, in this order:

1. Agree the plan: the levers in, the levers out and why, the budget, the cost limit.
2. Run the baseline, write five decision rules down, and price the plan with the final re-run held back.
3. Measure caching, then sweep model x effort x thinking together: each combination of the three is a **configuration**.
4. Measure every other change once, then try **combinations** of them (sets switched on together) on the best configurations.
5. Choose two results: the best at no more than today's cost, and the best within the cost limit.
6. Remove each kept change once, which gives each change's share.
7. Re-run both results in a fresh pass. Those are the numbers reported, and the user decides.

A **pass** (a "run" in the guide's other files) runs a set of configurations over the same tasks, interleaved, with the baseline (the current setup) always among them; a **full pass** covers the whole eval, less any tasks set aside. Every pass follows `shared/latency-optimization/measuring.md`, "Comparing two versions".

## Agree the plan

**A user who named a budget and said not to wait has agreed the plan: write it at the top of the report and start.** Otherwise show it in about a screenful: what will run, in what order, how long, the price as a range, and what they will have at the end.

**What is in:** every lever that fits this workload's shape (`shared/latency-optimization.md`, "Workload shape -> lever"), anything the user named, and anything newer than this guide (`shared/latency-optimization/levers.md`, "Levers this file doesn't name").

**What is out**, a line each, with the reason beside the lever. Confirm "not available" on the lever's fetched page, never on the cached `shared/platform-availability.md` alone, since a skip is the one decision the eval never gets to correct.

**Two decisions go with the plan**, in one `AskUserQuestion` call, unless the request or an earlier answer has settled them:

- **The budget for measuring**, in dollars and time: the whole plan, or a smaller one with what it leaves out.
- **The cost limit per task**, because the plan puts paid levers on the table; the cost question is in `shared/latency-optimization.md`, "What to ask, and when". A budget for measuring is not a cost limit per task: unless the user named a limit or said speed at any price, paid levers are priced and described ("not tried: above your cost limit"), not measured, except for pairings that could stay within the limit (see "What \"no extra cost\" means" in that file). A larger model or a higher effort level counts as paid too, but its cost per task is known only once it has run, so the sweep gives it the quick first pass and judges it on the cost measured there.

**Go back only if the plan outgrows what was approved**, with what fits and what would be left out. With nobody there, cut to fit and say so in the report.

## Write the rules down first

Write the decision rules and the plan in the report file before the first comparison, and each stage's results before reading the next stage's, so that no rule is chosen after seeing its result. A rule changed later carries its reason beside it.

**The baseline run comes first and carries no candidate**: the current setup alone, run twice side by side over the same tasks. The gap between the two is the noise, in seconds and in quality, so the rules are written with their numbers filled in. It also feeds the prices and the eval check, which comes before every search (`shared/latency-optimization/measuring.md`, "Checking the eval first").

1. **The wait and the percentile**, with any limit on a second wait the user watches, held to the same test as the quality bar. Where there is a target, what "meets the target" means: for example, the point estimate is under it in every pass.
2. **What clears the quality bar, with its number.** The bar is the one the user chose or the default (`shared/latency-optimization.md`, "What to ask, and when"); it decides what is kept, never what is tested. The test: for example, the lower end of the interval over tasks is at or above the bar. **It cuts both ways**: a point estimate within the noise of the bar gets another pass before it is called either way, and one still inside the noise after that is reported as undecided.
3. **The cost limit per task**, applied to whole configurations. A cost per task within the noise of the limit counts as within it; "no more than today's cost" is read the same way.
4. **What counts as a difference in seconds**: the test chosen under `shared/latency-optimization/measuring.md`, "Comparing two versions". For the quick first pass, also its subset of tasks and the margin under the quality bar that drops a configuration: for example, the quality noise plus a few points.
5. **How a tie is settled.** Configurations that rule 4's test can't separate are tied; choose by higher quality, then lower cost, then fewer changes from the baseline.

Settle with them:

- **Tasks set aside for the final re-run**, only if both sets keep enough tasks for the chosen percentile (`shared/latency-optimization/measuring.md`, "Percentiles and how many tasks they need"). Otherwise it is a fresh pass over the same tasks, and the report says so.
- **Total concurrency**, fixed for the whole search. Where concurrency or items per request is the lever, time the whole job at production's concurrency instead.
- **A baseline that fails the bar.** The first job is then a configuration that clears it, which serves as the baseline from here on.

## Price it, and hold back the final re-run

Fetch the **Models Overview** row and the **Pricing** row first. Before anything has run, price from the logs' or the code's token counts, and say the range is an estimate. After the baseline run, price the baseline from its measured cost per request, and each other configuration from a check that the API accepts it: about twenty requests spread over the task types, read only for acceptance, tokens and seconds. Say which limit binds, dollars or minutes, and re-price from what each stage cost.

**Hold back enough for the final re-run, and cut the plan before cutting that**: its one fresh full pass, plus two rounds of "Remove each kept change once".

**If what remains can't hold the whole plan, spend it in this order and stop where it runs out**: the single-request, log and count routes, caching first; the quick first pass over the model configurations; the first full pass of those still in; their later passes; the changes measured alone on the eval, by expected saving; the combinations.

**Fitting a small budget.** Start with whatever makes later runs cheaper (caching, where input tokens dominate the cost of a run). Shrink the slice of tasks before dropping the side-by-side baseline, which is never dropped. When the budget can't reach a final re-run, say so at the start and report directions with rough sizes: which are solid, which are hints, and what it would cost to settle each.

## Model, effort and thinking together

**Settle caching first**: time one representative request shape cold against cached, repeated. Once kept, it joins the baseline. It still meets the eval: where this search turned it on, the first pass carries one baseline without it.

Model, effort and thinking are one space: a larger model at lower effort can beat a smaller one at higher effort on both axes, or the reverse.

1. **Lay out the configurations.** Every model in the fetched lineup's current generation that the account can call (older models only if the project runs one now or the user asks) x every effort level that model accepts x the thinking settings it accepts (on, off, up-front thinking off). Read these from the **Models Overview** row, the **Effort Parameter** row and the **Thinking** row, above the current model as well as below. Where the task runs subagents, their model and effort are a separate axis, searched the same way, and the cost limit applies to the whole configuration. Every other lever stays at its baseline setting.
2. **Fast mode is a fourth axis where the cost limit admits it, where the user asked what it buys, or where it is paired with savings that could keep total cost per task within the limit, such as a smaller model.** Where no such pairing is promising, the options table lists it as "not tried: above your cost limit", with its price from the **Fast Mode** row.
3. **Run a quick first pass on rule 4's subset**: stratified, large enough for the chosen percentile, with the hardest tasks kept. If it can't hold every configuration, put off those with the highest measured cost and seconds per task, never by list price, and keep each model at its default settings, so that no model is left out whole.
4. **Drop only clear losers**: under the bar by more than rule 4's margin, or slower than another by more than the noise with no better quality and no lower cost. One that measures above the cost limit by more than the noise is marked "above your cost limit" and gets no full pass.
5. **Give the rest the full eval**, then carry forward the best configuration within the cost limit, the best at no more than today's cost where that is another one, and every configuration tied with either.

## Every other change once

Every other lever in the plan gets one measurement, in the profile's order, against the baseline and not against the changes kept so far, so that the order doesn't decide the verdicts. Use the cheapest route that can see it (`shared/latency-optimization/measuring.md`, "The cheapest route that can see a change"). A change timed on one request or sized from logs has shown seconds only, and still meets the eval once, in a combination or in "Remove each kept change once". Give each a status and a one-line reason:

- **kept**: it did its job on this workload - a shorter wait on the chosen metric, or for a limit, quality held, how many tasks it ended and the new worst case. Note whether it costs quality or money: one that does is a trade.
- **can't tell**: quality within the noise of the bar, or seconds within the noise. It stays in play where the point estimate is favorable.
- **dropped**: it fails the bar or the limit on the second wait by more than the noise, or it made what it targets measurably worse.

## Combinations on the best configurations

A change measured on one model is only an estimate on another, so:

- **The combinations**: every change off; every kept change that isn't a trade on; and that set plus, in turn, each trade and each "can't tell" still in play. Changes sized from the logs aren't crossed.
- **Changes that can't run together** go in alternative combinations, never in one.
  - What a message thread excludes: `shared/latency-optimization/levers.md`, "Message threads - stop re-sending the conversation".
- **Each runs on each configuration carried forward**, with the results in one table. Per-message effort is reset to each configuration's own accepted levels.
- **When the budget can't hold them all**, cut changes first, keeping those with the largest measured effects and any that moved the second wait; then configurations, keeping the best for each of the two results.
- **A stack counts only once that exact configuration has been measured**.

## Choose: two results

**Eligible**: a configuration, with the combination it carries, that clears the bar by rule 2, holds any limit on the second wait, and sits within the cost limit.

**Two results, side by side.** Take the fastest eligible configuration on the chosen wait twice: among those that cost no more per task than the baseline, and among all that are eligible. The first shows what the changes give with no money added, and the gap between the two is what the extra dollars buy. Where one configuration is both, as it is whenever the cost limit is no higher than today's cost, say so. Rule 5 settles ties, and each result lists its tied set. Where a target was given, say whether each result meets it.

**Recommend one, and say what would change the choice.** The user decides, and may choose another configuration.

## Remove each kept change once

In the same passes as each result, remove each kept change once, caching included. A sweep setting the result changed (model, effort, thinking, fast mode) counts as a kept change: set it back to the baseline's. **A kept change's share is how the result's seconds, quality and cost per task move when it alone is removed.** Changes interact, so the shares needn't add up to the whole gain. A kept change whose removal changes nothing measurable on what it targets comes out, since fewer changes is better.

In those passes, also add once each change left out of the combinations and each one that hasn't yet met the eval. An addition that helps goes in, and the check repeats once on the new result.

## Final re-run, then hand over

Re-run each result, up to two of its ties and the baseline in a fresh full pass, on the tasks set aside where there are any, and report those numbers.

**Three full passes, the final re-run included, for each result and the baseline.** A pass under "Remove each kept change once" counts for every configuration it runs. Other configurations can stay at one pass, marked indicative; a result short of three is reported as provisional.

**If a result fails the bar or the limit on the second wait there**, take the next in the tied set, or the next eligible configuration, and re-run that one.

**Hand over** the two results, their ties and the baseline, side by side: seconds at the chosen percentile, the second wait if there is one, quality, cost per task and the number of full passes, and under each result every kept change's share (where the search ended before a change was removed, its own measured ratio, labeled so; nothing more is billed just to fill in the report). During the search, settings stay in the test runner or behind a flag. The chosen result's changes then follow the guide's ground rule 4: uncommitted edits, one change at a time, or a patch file each where the user is away, committed only on the user's word. Offer to commit the report and the timing code, with "don't commit" as an option. After cutover, check the production timing logs at the chosen percentile.

## When it ends

- **The plan is done**: every lever in it has a measurement, and the sweep and the combinations have run.
- **The target is met.** With the user there, say so and ask whether to go on, with "stop here" recommended. Unattended, stop searching.
- **The budget or the time is down to what was held back.**
- **The user says stop.** Nothing more is billed: report what stands.

In the first three cases the closing stages still run, from "Choose: two results" to the final re-run. However it ends, the report lists the levers not tried, the configurations not run and the combinations not crossed, each with its expected size and the cost to test it. When the baseline is both results, the finding is "no changes recommended".

## The options table and the longer report

**The options table** has one row per lever looked at: `Option | What it moves | Status | Result: seconds, quality, cost | Note`.

- **Status** is one of four: kept / dropped / can't tell / not tried. "Not tried" carries its reason: doesn't apply here, not available, already in the baseline, not asked for, small expected gain, above your cost limit (with the price; where the limit is the default and not one the user named, say that no extra cost was agreed), out of budget, needs an eval.
- **Result** is the ratio to the same pass's baseline with its interval, then quality and cost per task. **Note** says which route measured it, and what a trade gives up.
- **The guide's tags on diffs follow from the status**: kept, dropped and can't tell are *measured* once the change has met the eval and *quality not checked* until then; not tried is *proposed*.

**The report** follows the skeleton in `shared/latency-optimization.md`, "What to hand back", with a plot or table of every configuration under its results and the options table as what was tried. It adds two sections: **the rules written beforehand**, with the budget approved and what was spent; and **combinations by configurations**, with what the first pass dropped, on what number, and what was left out.
