# Live Documentation Sources

This file lists the URLs of the current docs on platform.claude.com and of the SDK repositories.

## How to fetch

- The recommended way is the Claude Platform docs MCP server. If its tools `search_docs` and `get_doc` are available in this session, use them; it also has `get_navigation` and `get_api_endpoint`. A tool is this server's only if its server's name contains `claude-platform`; in Claude Code the full name starts with `mcp__` and that server name, such as `mcp__claude-platform-docs__search_docs`. A `search_docs` tool of any other server is not this server's.
- If the docs MCP server's tools are not available, or a call to one of them fails, use a web fetch tool or `curl` (docs URLs ending in `.md` return Markdown). Try the fetch rather than assuming it's blocked.

## Claude API Documentation URLs

### Models & Pricing

| Topic | URL | What to look for |
| --- | --- | --- |
| Models Overview | `https://platform.claude.com/docs/en/about-claude/models/overview.md` | "Extract current model IDs, context windows, pricing, and comparative latency for all Claude models" |
| Migration Guide | `https://platform.claude.com/docs/en/about-claude/models/migration-guide.md` | "List the per-model migration guides, so the one for the target model can be fetched next" |
| What's New in Claude Fable 5.2 | `https://platform.claude.com/docs/en/models/fable-5-2/whats-new-fable-5-2.md` | "Extract capabilities, API changes, and availability for Claude Fable 5.2 and Claude Mythos 5.2" |
| Prompting Claude Fable 5.2 | `https://platform.claude.com/docs/en/build-with-claude/prompt-engineering/prompting-claude-fable-5-2.md` | "Extract prompt text and advice on effort, early stopping, approvals, code ownership, progress updates, subagents, built-up caution, instructions and harnesses written for earlier models, reports and refusals, and the order to apply that advice, for Claude Fable 5.2 and Claude Mythos 5.2" |
| Introducing Claude Fable 5 | `https://platform.claude.com/docs/en/about-claude/models/introducing-claude-fable-5.md` | "Extract capabilities, API changes, and availability stages for Claude Fable 5 and Claude Mythos 5" |
| Pricing | `https://platform.claude.com/docs/en/about-claude/pricing.md` | "Extract current pricing per million tokens for input and output" |
| Cost Optimization | `https://platform.claude.com/docs/en/about-claude/models/optimizing-for-cost-and-intelligence.md` | "Extract measured cost levers, cache and batch savings, effort and model cost-per-task comparisons, budget controls, multi-model guidance, and how to tell the model that time matters and show it the elapsed time" |
| Reduce Latency | `https://platform.claude.com/docs/en/test-and-evaluate/strengthen-guardrails/reduce-latency.md` | "Extract every way the page lists to reduce latency, and how it says to measure latency" |
| Release Notes | `https://platform.claude.com/docs/en/release-notes/overview.md` | "Extract recent entries that add or change a model, feature, parameter or default, with dates" |
| Features Overview | `https://platform.claude.com/docs/en/build-with-claude/overview.md` | "Extract the list of features with what each is for and where it is available" |

### Core Features

| Topic | URL | What to look for |
| --- | --- | --- |
| Extended Thinking | `https://platform.claude.com/docs/en/build-with-claude/extended-thinking.md` | "Extract extended thinking parameters, budget_tokens requirements, and usage examples" |
| Adaptive Thinking | `https://platform.claude.com/docs/en/build-with-claude/adaptive-thinking.md` | "Extract adaptive thinking setup, effort levels, and Claude Opus 5.6 usage examples" |
| Thinking | `https://platform.claude.com/docs/en/build-with-claude/thinking.md` | "Extract the thinking configuration per model, which models can run without thinking and how to check it through the Models API, the display options with their beta headers and streaming behavior, which models write progress updates, and how thinking relates to effort" |
| Effort Parameter | `https://platform.claude.com/docs/en/build-with-claude/effort.md` | "Extract effort levels, cost-quality tradeoffs, interaction with thinking, and the two ways to change effort mid-conversation" |
| Per-message Effort | `https://platform.claude.com/docs/en/build-with-claude/effort-per-message.md` | "Extract the per-message effort request shape (system message and beta header), where the message must go, when a change takes effect and how long it holds, its errors and restrictions, and the platforms and models that support it" |
| Tool Use | `https://platform.claude.com/docs/en/agents-and-tools/tool-use/overview.md` | "Extract tool definition schema, tool_choice options, and handling tool results" (async tools have their own pages in the same folder: async-tools.md, make-tool-calls-async.md, async-tool-loop.md, handle-async-tool-output-safely.md, manage-async-tool-calls.md, async-tools-with-other-features.md, async-tool-errors.md) |
| Streaming | `https://platform.claude.com/docs/en/build-with-claude/streaming.md` | "Extract streaming event types, SDK examples, and best practices" |
| Prompt Caching | `https://platform.claude.com/docs/en/build-with-claude/prompt-caching.md` | "Extract cache_control usage, cache durations, pre-warming and what it rejects, what invalidates the cache, concurrent-request timing, pricing benefits, and implementation examples" |
| Cache Diagnostics | `https://platform.claude.com/docs/en/build-with-claude/cache-diagnostics.md` | "Extract how to find out why a request missed the prompt cache, and any beta header it needs" |
| Preserved Thinking | `https://platform.claude.com/docs/en/build-with-claude/preserved-thinking/prefix-checks.md` | "Extract which edits to earlier turns are checked, on which models, what a failed check does on each, and how to handle both outcomes" |
| Fast Mode | `https://platform.claude.com/docs/en/build-with-claude/fast-mode.md` | "Extract supported models and which need a beta header, platform availability, access, pricing and which tokens it applies to, what it can't be combined with, rate limits, what fast mode speeds up (output tokens per second versus time to first token), caching interaction, and the fallback pattern" |
| Task Budgets | `https://platform.claude.com/docs/en/build-with-claude/task-budgets.md` | "Extract what a task budget counts, how the model sees and paces to it, supported models and beta header, and what happens when it runs out" |
| Mid-conversation System Messages | `https://platform.claude.com/docs/en/build-with-claude/mid-conversation-system-messages.md` | "Extract how to append a system message mid-conversation, which models accept it, turn-scoped messages and their beta header, and the effect on the prompt cache" |

### Media & Files

| Topic | URL | What to look for |
| --- | --- | --- |
| Vision | `https://platform.claude.com/docs/en/build-with-claude/vision.md` | "Extract supported image formats, size limits, resolution and token cost, and code examples" |
| PDF Support | `https://platform.claude.com/docs/en/build-with-claude/pdf-support.md` | "Extract PDF handling capabilities, limits, and examples" |

### API Operations

| Topic | URL | What to look for |
| --- | --- | --- |
| Create a Message | `https://platform.claude.com/docs/en/api/messages/create.md` | "Extract the response fields, the usage object including cache and thinking token counts, stop reasons, and the streaming event types" |
| Batch Processing | `https://platform.claude.com/docs/en/build-with-claude/batch-processing.md` | "Extract batch API endpoints, request format, and polling for results" |
| Files API | `https://platform.claude.com/docs/en/build-with-claude/files.md` | "Extract file upload, download, expiration (expires_in_seconds), referencing in messages, supported types, and the migration steps from files-api-2025-04-14" |
| Token Counting | `https://platform.claude.com/docs/en/build-with-claude/token-counting.md` | "Extract token counting API usage and examples" |
| Rate Limits | `https://platform.claude.com/docs/en/api/rate-limits.md` | "Extract current rate limits by tier and model" |
| Usage and Cost Analytics API | `https://platform.claude.com/docs/en/manage-claude/usage-cost-analytics-api.md` | "Extract the usage and cost endpoints, the beta header, credentials for each organization type and platform, dimensions and filters, date-range and time-bucket limits, data freshness, and the migration table from the legacy reports" |
| User Profiles | `https://platform.claude.com/docs/en/manage-claude/user-profiles.md` | "List the pages it links to, so the right one can be fetched next: `how-user-profiles-work` says who needs them, `attribute-requests` has each SDK's create and attribution code, `manage-profiles` the update and delete code, `platforms` the rules for each cloud platform, `check-eligibility` which customers are eligible for zero data retention" |
| API versions | `https://platform.claude.com/docs/en/api/versioning.md` | "Extract each version's migration guide URL" |
| Errors | `https://platform.claude.com/docs/en/api/errors.md` | "Extract HTTP error codes, meanings, and retry guidance" |
| Amazon Bedrock | `https://platform.claude.com/docs/en/build-with-claude/claude-in-amazon-bedrock.md` | "Extract the AnthropicBedrockMantle client per language, `anthropic.`-prefixed model IDs, auth paths, feature availability, and regions" |
| Amazon Bedrock (`bedrock-runtime`) | `https://platform.claude.com/docs/en/build-with-claude/claude-on-amazon-bedrock-legacy.md` | "Extract the AnthropicBedrock client per language, the model IDs, the global and regional endpoints, and the features not supported" |
| Claude Platform on AWS | `https://platform.claude.com/docs/en/build-with-claude/claude-platform-on-aws.md` | "Extract the AnthropicAWS client per language, SigV4 auth, credential precedence, short-term API keys, workspace_id, and region requirements" |
| Claude Platform on AWS - IAM actions | `https://platform.claude.com/docs/en/api/claude-platform-on-aws-iam-actions.md` | "Extract the IAM action names, resource ARNs, and policy examples required for each API capability" |
| Claude Models on Google Cloud (Anthropic managed) | `https://platform.claude.com/docs/en/build-with-claude/claude-models-on-google-cloud/anthropic-managed.md` | "Extract the AnthropicGoogleCloud client per language, credentials, settings, and unsupported features" |

### OpenTelemetry

| Topic | URL | What to look for |
| --- | --- | --- |
| OpenTelemetry overview | `https://platform.claude.com/docs/en/manage-claude/opentelemetry.md` | "Extract SDK vs API tracing coverage, content modes and limits, example traces, and token counting rules" |
| SDK tracing | `https://platform.claude.com/docs/en/manage-claude/opentelemetry/sdk.md` | "Extract the install command for my language, tracer provider setup, SDK options and environment variables" |
| API tracing | `https://platform.claude.com/docs/en/manage-claude/opentelemetry/api.md` | "Extract how to add a destination through the Admin API or the Console, workspace selection, traceparent propagation, delivery rules, limits and delivery errors" |
| Telemetry destinations API reference | `https://platform.claude.com/docs/en/api/beta/organization/telemetry_destinations.md` | "Extract the create, list, update, delete and test requests for telemetry destinations and their workspaces, every request field, and the response fields including state and delivery_health" |
| Span reference | `https://platform.claude.com/docs/en/api/opentelemetry/spans.md` | "Extract span names, parents and children, and the attributes of the span I ask about" |

If a fetch fails, use `shared/opentelemetry.md`.

### Admin API (Organization Management)

| Topic | URL | What to look for |
| --- | --- | --- |
| Admin API Guide | `https://platform.claude.com/docs/en/manage-claude/admin-api.md` | "Extract Admin API authentication, SDK/CLI usage, and member/invite/key management" |
| Admin API Reference | `https://platform.claude.com/docs/en/api/admin.md` | "Extract endpoint parameters, responses, and pagination for the Admin API" |
| Workspaces | `https://platform.claude.com/docs/en/manage-claude/workspaces.md` | "Extract workspace create/list/archive and member management via API" |
| Rate Limits API | `https://platform.claude.com/docs/en/manage-claude/rate-limits-api.md` | "Extract org and workspace rate limit report endpoints and filters" |
| WIF Admin | `https://platform.claude.com/docs/en/manage-claude/wif-admin-api.md` | "Extract service account, federation issuer, and federation rule management" |
| Usage & Cost Reports (legacy) | `https://platform.claude.com/docs/en/manage-claude/usage-cost-api.md` | "Extract the legacy usage_report and cost_report endpoints (curl-only, not in the SDKs) and which platforms offer them" |

### Tools

| Topic | URL | What to look for |
| --- | --- | --- |
| Code Execution | `https://platform.claude.com/docs/en/agents-and-tools/tool-use/code-execution-tool.md` | "Extract code execution tool setup, file upload, container reuse, and response handling" |
| Computer Use | `https://platform.claude.com/docs/en/agents-and-tools/tool-use/computer-use-tool.md` | "Extract the computer_toolset_20260801 setup (configs, member tools, batch actions, toolset_name on results), the API support section, and the migration steps from computer_20251124" |
| Bash Tool | `https://platform.claude.com/docs/en/agents-and-tools/tool-use/bash-tool.md` | "Extract bash tool schema, reference implementation, and security considerations" |
| Text Editor | `https://platform.claude.com/docs/en/agents-and-tools/tool-use/text-editor-tool.md` | "Extract text editor tool commands, schema, and reference implementation" |
| Memory Tool | `https://platform.claude.com/docs/en/agents-and-tools/tool-use/memory-tool.md` | "Extract memory tool commands, directory structure, and implementation patterns" |
| Tool Search | `https://platform.claude.com/docs/en/agents-and-tools/tool-use/tool-search-tool.md` | "Extract tool search setup, when to use, and cache interaction" |
| Parallel Tool Use | `https://platform.claude.com/docs/en/agents-and-tools/tool-use/parallel-tool-use.md` | "Extract execution semantics for several tool calls in one response, the result-formatting rules that keep parallel calls working, and how to disable them" |
| Programmatic Tool Calling | `https://platform.claude.com/docs/en/agents-and-tools/tool-use/programmatic-tool-calling.md` | "Extract PTC setup, script execution model, tool invocation from code, and when it pays" |
| Fine-grained Tool Streaming | `https://platform.claude.com/docs/en/agents-and-tools/tool-use/fine-grained-tool-streaming.md` | "Extract how to stream tool inputs as they are written, availability, and how to handle invalid or partial JSON" |
| Skills | `https://platform.claude.com/docs/en/agents-and-tools/agent-skills/overview.md` | "Extract skill folder structure, SKILL.md format, and loading behavior" |
| Skills Guide | `https://platform.claude.com/docs/en/build-with-claude/skills-guide.md` | "Extract the Skills API (/v1/skills) usage and the migration steps from skills-2025-10-02" |

### Advanced Features

| Topic | URL | What to look for |
| --- | --- | --- |
| Structured Outputs | `https://platform.claude.com/docs/en/build-with-claude/structured-outputs.md` | "Extract output_config.format usage, schema enforcement, and grammar compilation and caching" |
| Compaction | `https://platform.claude.com/docs/en/build-with-claude/compaction.md` | "Extract compaction setup, every way it can be triggered, trigger config, supported models and beta headers, and streaming with compaction" |
| Message Threads | `https://platform.claude.com/docs/en/build-with-claude/message-threads.md` | "Extract the thread field rules, replay and what ends a thread, how long a thread lasts, cache_control on a thread, effect on price and rate limits, the SDK helper for my language, unsupported features, availability, and data retention" |
| Context Editing | `https://platform.claude.com/docs/en/build-with-claude/context-editing.md` | "Extract context editing thresholds, what gets cleared, the minimum-to-clear setting, the effect on the prompt cache, and configuration" |
| Citations | `https://platform.claude.com/docs/en/build-with-claude/citations.md` | "Extract citation format and implementation" |
| Context Windows | `https://platform.claude.com/docs/en/build-with-claude/context-windows.md` | "Extract context window sizes and token management" |

### Managed Agents

Use these when a managed-agents binding, behavior, or wire-level detail isn't covered in the cached `shared/managed-agents-*.md` concept files or in `{lang}/managed-agents/README.md`.

| Topic | URL | What to look for |
| --- | --- | --- |
| Overview | `https://platform.claude.com/docs/en/managed-agents/overview.md` | "Extract the high-level architecture and how agents/sessions/environments/vaults fit together" |
| Quickstart | `https://platform.claude.com/docs/en/managed-agents/quickstart.md` | "Extract the minimal end-to-end agent -> environment -> session -> stream code path" |
| Agent Setup | `https://platform.claude.com/docs/en/managed-agents/agent-setup.md` | "Extract agent create/update/list-versions/archive lifecycle and parameters" |
| Define Outcomes | `https://platform.claude.com/docs/en/managed-agents/define-outcomes.md` | "Extract outcome definitions, evaluation hooks, and success criteria configuration" |
| Sessions | `https://platform.claude.com/docs/en/managed-agents/sessions.md` | "Extract session lifecycle, status transitions, idle/terminated semantics, and resume rules" |
| Environments | `https://platform.claude.com/docs/en/managed-agents/environments.md` | "Extract environment config (cloud/networking), management endpoints, and reuse model" |
| Self-Hosted Sandboxes | `https://platform.claude.com/docs/en/managed-agents/self-hosted-sandboxes.md` | "Extract config:{type:self_hosted}, ANTHROPIC_ENVIRONMENT_KEY, EnvironmentWorker.run/handle_item, environments.work.poller(drain), beta_agent_toolset, ant beta:worker poll/run, webhook-driven wake, memory stores (ANTHROPIC_WORK_SECRET, memory_sync_interval/memory_sync_deletions)" |
| Self-Hosted Sandboxes - Security | `https://platform.claude.com/docs/en/managed-agents/self-hosted-sandboxes-security.md` | "Extract what the customer owns (hardening, egress, key custody, trust boundaries) vs what Anthropic cannot do" |
| Events and Streaming | `https://platform.claude.com/docs/en/managed-agents/events-and-streaming.md` | "Extract event stream types, stream-first ordering, reconnect/dedupe, and steering patterns" |
| Tools | `https://platform.claude.com/docs/en/managed-agents/tools.md` | "Extract built-in toolset, custom tool definitions, and tool result wire format" |
| Files | `https://platform.claude.com/docs/en/managed-agents/files.md` | "Extract file upload, mount paths, session resources, and listing/downloading session outputs" |
| Web Search & Fetch Restrictions | `https://platform.claude.com/docs/en/managed-agents/tools-web-restrictions.md` | "Extract `allowed_domains` / `blocked_domains` rules and validation errors, how `allowed_hosts` and the organization's Console web settings apply in a session, and mid-session changes" |
| Permission Policies | `https://platform.claude.com/docs/en/managed-agents/permission-policies.md` | "Extract permission policy types (`always_allow` / `always_ask` / `auto`), the three `auto` outcomes, policies on custom tools, the `evaluated_permission` + `evaluation` event fields, and per-tool config" |
| Multi-Agent | `https://platform.claude.com/docs/en/managed-agents/multiagent-orchestration.md` | "Extract multi-agent composition patterns, sub-agent invocation, and result handoff" |
| Observability | `https://platform.claude.com/docs/en/managed-agents/observability.md` | "Extract logging, tracing, and usage telemetry exposed by managed agents" |
| Webhooks | `https://platform.claude.com/docs/en/managed-agents/webhooks.md` | "Extract webhook endpoint registration, HMAC signature verification, supported event types, and delivery semantics" |
| GitHub | `https://platform.claude.com/docs/en/managed-agents/github.md` | "Extract github_repository resource shape, multi-repo mounting, and token rotation" |
| MCP Connector | `https://platform.claude.com/docs/en/managed-agents/mcp-connector.md` | "Extract MCP server declaration on agents and vault-based credential injection at session" |
| Vaults | `https://platform.claude.com/docs/en/managed-agents/vaults.md` | "Extract vault create, credential add/rotate, OAuth refresh shape, and archive" |
| Skills | `https://platform.claude.com/docs/en/managed-agents/skills.md` | "Extract skill packaging and loading model for managed agents" |
| Memory | `https://platform.claude.com/docs/en/managed-agents/memory.md` | "Extract memory resource shape, scoping, and lifecycle" |
| Onboarding | `https://platform.claude.com/docs/en/managed-agents/onboarding.md` | "Extract first-run setup, prerequisites, and account/region requirements" |
| Cloud Containers | `https://platform.claude.com/docs/en/managed-agents/cloud-containers.md` | "Extract cloud container runtime, image config, and network/storage knobs" |
| Migration | `https://platform.claude.com/docs/en/managed-agents/migration.md` | "Extract migration paths from earlier APIs/preview shapes to GA managed agents" |

### Anthropic CLI

The `ant` CLI exposes every API resource as a subcommand. It is the recommended way to keep agents, environments, skills, memory stores, vaults and deployments as version-controlled files (`ant apply` - see `shared/anthropic-cli.md`).

| Topic | URL | What to look for |
| --- | --- | --- |
| Anthropic CLI | `https://platform.claude.com/docs/en/cli-sdks-libraries/cli/quickstart.md` | "Extract CLI install, authentication, command structure, and sending a first request" |
| `ant apply` | `https://platform.claude.com/docs/en/cli-sdks-libraries/cli/apply.md` | "Extract the file layout per resource kind, how a file's kind is inferred, path references between files, `claude-lock.json`, the flags (`--dry-run`, `--yes`, `--force`, `--prune`, `--upgrade`, `--lock-file`), and the CI setup" |
| `ant beta:sessions connect` | `https://platform.claude.com/docs/en/cli-sdks-libraries/cli/sessions-connect.md` | "Extract the interactive session viewer: keybindings, tool-call allow/deny prompt, `--web` local viewer and its URL/lifetime rules" |
| Authentication overview | `https://platform.claude.com/docs/en/manage-claude/authentication.md` | "Extract the credential options (API keys, interactive OAuth login, Workload Identity Federation) and when to use each" |
| WIF reference | `https://platform.claude.com/docs/en/manage-claude/wif-reference.md` | "Extract credential precedence order, the profile configuration file schema, and the configuration directory layout" |
| Terraform | `https://platform.claude.com/docs/en/cli-sdks-libraries/sdks/terraform.md` | "Extract installation, authentication, the credentials each kind of resource needs, how each resource behaves under Terraform, and importing existing resources, or the links to the pages that cover them" |

---

## Anthropic SDK Repositories

Fetch these when a binding (class, method, namespace, field) isn't covered in the cached `{lang}/` skill files or in the managed-agents docs above. The SDKs include beta managed-agents support for `/v1/agents`, `/v1/sessions`, `/v1/environments`, and related resources - search the repo for `BetaManagedAgents`, `beta.agents`, `beta.sessions`, or the equivalent namespace for that language.

| SDK | URL | What to look for |
| --- | --- | --- |
| Python | `https://github.com/anthropics/anthropic-sdk-python` | "Extract beta managed-agents namespaces, classes, and method signatures (`client.beta.agents`, `client.beta.sessions`)" |
| TypeScript | `https://github.com/anthropics/anthropic-sdk-typescript` | "Extract beta managed-agents namespaces, classes, and method signatures (`client.beta.agents`, `client.beta.sessions`)" |
| Java | `https://github.com/anthropics/anthropic-sdk-java` | "Extract beta managed-agents classes, builders, and method signatures (`client.beta().agents()`, `BetaManagedAgents*`)" |
| Go | `https://github.com/anthropics/anthropic-sdk-go` | "Extract beta managed-agents types and method signatures (`client.Beta.Agents`, `BetaManagedAgents*` event types)" |
| Ruby | `https://github.com/anthropics/anthropic-sdk-ruby` | "Extract beta managed-agents methods and parameter shapes (`client.beta.agents`, `client.beta.sessions`)" |
| C# | `https://github.com/anthropics/anthropic-sdk-csharp` | "Extract beta managed-agents classes and method signatures (NuGet package, `BetaManagedAgents*` types)" |
| PHP | `https://github.com/anthropics/anthropic-sdk-php` | "Extract beta managed-agents classes and method signatures (`$client->beta->agents`, `BetaManagedAgents*` params)" |
| Rust | `https://github.com/anthropics/anthropic-sdk-rust` | "Extract method signatures from `api.md` (`client.beta().agents()`, `BetaManagedAgents*` types)" |

Each SDK repo also ships runnable programs under `examples/` - including, except in Rust, the refusal-fallback / `fallbacks` examples (client-side middleware registration, fallback state, server-side `fallbacks` param). Fetch those for exact per-language syntax instead of translating another language's example.

### SDK major-version upgrade guides

Authoritative change lists for upgrading the SDK package itself across a major version. The bundled `{lang}/claude-api/sdk-upgrade.md` is the executable form; when the two disagree, the repository guide wins.

| SDK | URL | What to look for |
| --- | --- | --- |
| Python (0.x -> 1.x) | `https://github.com/anthropics/anthropic-sdk-python/blob/main/MIGRATION.md` | "Extract every breaking change with its before/after code, the new minimum Python version, and the upgrade command" |

---

## Fallback Strategy

If a fetch fails (network issues, URL changed):

1. Use cached content from the language-specific files (note the cache date)
2. Inform user the data may be outdated
3. Suggest they check platform.claude.com or the GitHub repos directly
