# Managed Agents - Endpoint Reference

All endpoints require an `anthropic-version` header (for example `2026-10-21`) and an API key, sent in the `x-api-key` header or as `Authorization: Bearer <key>` (the SDK releases that send `2026-10-21` use Bearer). Managed Agents endpoints additionally require the `anthropic-beta` header.

> Most users should define agents and environments as version-controlled files synced with `ant apply` - see `shared/anthropic-cli.md`. The endpoints below are the underlying API that the CLI and SDKs drive.

## Beta Headers

```
anthropic-beta: managed-agents-2026-04-01
```

The SDK adds this header automatically for all `client.beta.{agents,environments,sessions,vaults,deployments,deployment_runs}.*` calls. Memory store endpoints (`client.beta.memory_stores.*`) use `agent-memory-2026-07-22` instead, which the SDK also sets; sending both headers on a memory store request returns a 400. The Files and Skills APIs are out of beta and need no beta header.

---

## SDK Method Reference

All resources are under the `beta` namespace. Python and TypeScript share identical method names.

| Resource | Python / TypeScript (`client.beta.*`) | Go (`client.Beta.*`) |
| --- | --- | --- |
| Agents | `agents.create` / `retrieve` / `update` / `list` / `archive` | `Agents.New` / `Get` / `Update` / `List` / `Archive` |
| Agent Versions | `agents.versions.list` | `Agents.Versions.List` |
| Environments | `environments.create` / `retrieve` / `update` / `list` / `delete` / `archive` | `Environments.New` / `Get` / `Update` / `List` / `Delete` / `Archive` |
| Environment Work (self-hosted) | `environments.work.poller` / `stats` / `stop` | See `shared/managed-agents-self-hosted-sandboxes.md` |
| Sessions | `sessions.create` / `retrieve` / `update` / `list` / `delete` / `archive` | `Sessions.New` / `Get` / `Update` / `List` / `Delete` / `Archive` |
| Session Events | `sessions.events.list` / `send` / `stream` | `Sessions.Events.List` / `Send` / `StreamEvents` |
| Session Threads | `sessions.threads.list` / `retrieve` / `archive`; `sessions.threads.events.list` / `stream` | `Sessions.Threads.List` / `Get` / `Archive`; `Sessions.Threads.Events.List` / `StreamEvents` |
| Session Resources | `sessions.resources.add` / `retrieve` / `update` / `list` / `delete` | `Sessions.Resources.Add` / `Get` / `Update` / `List` / `Delete` |
| Deployments | `deployments.create` / `update` / `pause` / `unpause` / `archive` / `run` | Not yet documented - fetch the SDK repo (`shared/live-sources.md`) |
| Deployment Runs | `deployment_runs.list` / `retrieve` (TS: `deploymentRuns.*`) | Not yet documented - fetch the SDK repo (`shared/live-sources.md`) |
| Vaults | `vaults.create` / `retrieve` / `update` / `list` / `delete` / `archive` | `Vaults.New` / `Get` / `Update` / `List` / `Delete` / `Archive` |
| Credentials | `vaults.credentials.create` / `retrieve` / `update` / `list` / `delete` / `archive` / `mcp_oauth_validate` | `Vaults.Credentials.New` / `Get` / `Update` / `List` / `Delete` / `Archive` / `McpOauthValidate` |
| Memory Stores | `memory_stores.create` / `retrieve` / `update` / `list` / `delete` / `archive` | `MemoryStores.New` / `Get` / `Update` / `List` / `Delete` / `Archive` |
| Memories | `memory_stores.memories.create` / `retrieve` / `update` / `list` / `delete` | `MemoryStores.Memories.New` / `Get` / `Update` / `List` / `Delete` |
| Memory Versions | `memory_stores.memory_versions.list` / `retrieve` / `redact` | `MemoryStores.MemoryVersions.List` / `Get` / `Redact` |

**Naming quirks to watch for:**
- Agents and Session Threads have **no delete** - only `archive`. Archive is **permanent**: the agent becomes read-only, new sessions cannot reference it, and there is no unarchive. Environments, Sessions, Vaults, Credentials, and Memory Stores have both `delete` and `archive`; Session Resources, Files, Skills, and Memories are `delete`-only; Memory Versions have neither - only `redact`.
- Session resources use `add` (not `create`).
- Go's event stream is `StreamEvents` (not `Stream`).
- The self-hosted worker class is `EnvironmentWorker` from `anthropic.lib.environments` / `@anthropic-ai/sdk/helpers/beta/environments` / `anthropic-sdk-go/v2/lib/environments`; `client.beta.environments.work.worker(...)` is a factory that returns the same class, alongside the `environments.work.poller/stats/stop` client methods.

**Agent shorthand:** `agent` on session create accepts three forms - a bare string (`agent="agent_abc123"`, latest version), a pinned reference `{type: "agent", id, version}`, or `{type: "agent_with_overrides", id, version?, model?, system?, tools?, mcp_servers?, skills?}` to override those fields for this session only (see `shared/managed-agents-core.md` -> Override agent configuration for a session).

**Model shorthand:** `model` on agent create accepts either a bare string (`model="claude-opus-5-6"` - uses `standard` speed) or the full config object, which takes `speed`, `effort`, and `inference_geo` alongside `id`: `{id: "claude-opus-5-5", speed: "fast"}`, `{id: "claude-opus-5-6", effort: "high"}`, `{id: "claude-opus-5-6", inference_geo: "us"}`. `effort` accepts a level string (`low`/`medium`/`high`/`xhigh`/`max`) or `{type: "<level>"}`, and in a per-session `model` override it sets the session's effort level (the agent's own `effort` isn't carried over, and a `model` override without `effort` runs at that model's default effort level). `inference_geo` (`"us"` | `"global"`) pins the geography serving the agent's model requests, and is also applied in a per-session `model` override. See `shared/managed-agents-core.md` -> Effort on the agent model / Pinning inference geography. Note: in Managed Agents, `speed: "fast"` works on Claude Opus 5.5 (Claude API and Claude Models on Google Cloud (Anthropic managed)) and Claude Opus 5 (Claude API only); for Messages API requests and other platforms, see SKILL.md -> Fast Mode. Opus 4.7 and Opus 4.8 fast mode have been removed; `speed: "fast"` on either returns an error.

---

## Agents

**Step one of every flow.** Sessions require a pre-created agent.

| Method   | Path                                             | Operation        | Description                              |
| -------- | ------------------------------------------------ | ---------------- | ---------------------------------------- |
| `GET` | `/v1/agents` | ListAgents | List agents |
| `POST` | `/v1/agents` | CreateAgent | Create a saved agent configuration |
| `GET` | `/v1/agents/{agent_id}` | GetAgent | Get agent details |
| `POST` | `/v1/agents/{agent_id}` | UpdateAgent | Update agent configuration. `version` is **optional**: supply it (>= 1) for optimistic concurrency - a mismatch returns 409 - or omit it for an unconditional last-write-wins update. |
| `POST` | `/v1/agents/{agent_id}/archive` | ArchiveAgent | Archive an agent. Makes it **read-only**; existing sessions continue, new sessions cannot reference it. No unarchive - this is the terminal state. |
| `GET` | `/v1/agents/{agent_id}/versions` | ListAgentVersions | List agent versions |

## Sessions

| Method   | Path                                             | Operation        | Description                              |
| -------- | ------------------------------------------------ | ---------------- | ---------------------------------------- |
| `GET` | `/v1/sessions` | ListSessions | List sessions (paginated) |
| `POST` | `/v1/sessions` | CreateSession | Create a new session |
| `GET` | `/v1/sessions/{session_id}` | GetSession | Get session details |
| `POST` | `/v1/sessions/{session_id}` | UpdateSession | Update session `metadata`/`title`, `agent.tools`/`agent.mcp_servers` (session-local override; session must be `idle`), or `budget` - change the cap (higher or lower; the new value must exceed the consumed list cost) or remove it with `null`; removal is one-way, and a budget can never be added post-create. `vault_ids` is create-only (rejected on update). See `shared/managed-agents-core.md` -> Updating the agent configuration mid-session / Session budgets. |
| `DELETE` | `/v1/sessions/{session_id}` | DeleteSession | Delete a session |
| `POST` | `/v1/sessions/{session_id}/archive` | ArchiveSession | Archive a session |

## Events

| Method   | Path                                             | Operation        | Description                              |
| -------- | ------------------------------------------------ | ---------------- | ---------------------------------------- |
| `GET` | `/v1/sessions/{session_id}/events` | ListEvents | List events (polling, paginated) |
| `POST` | `/v1/sessions/{session_id}/events` | SendEvents | Send events (user message, tool result) |
| `GET` | `/v1/sessions/{session_id}/events/stream` | StreamEvents | Stream events via SSE. Optional `event_deltas[]=agent.message` / `agent.thinking` opts in to live-preview `event_start`/`event_delta` events - see `shared/managed-agents-events.md` § Live previews. |

## Session Threads

Per-subagent event streams in multiagent sessions. See `shared/managed-agents-multiagent.md`.

| Method   | Path                                             | Operation        | Description                              |
| -------- | ------------------------------------------------ | ---------------- | ---------------------------------------- |
| `GET` | `/v1/sessions/{session_id}/threads` | ListThreads | List threads (paginated) |
| `GET` | `/v1/sessions/{session_id}/threads/{thread_id}` | GetThread | Retrieve one thread (carries `agent` snapshot, `status`, `parent_thread_id`, `stats`, `usage`) |
| `POST` | `/v1/sessions/{session_id}/threads/{thread_id}/archive` | ArchiveThread | Archive a thread |
| `GET` | `/v1/sessions/{session_id}/threads/{thread_id}/events` | ListThreadEvents | List past events for one thread (paginated) |
| `GET` | `/v1/sessions/{session_id}/threads/{thread_id}/stream` | StreamThreadEvents | Stream one thread via SSE (SDK: `threads.events.stream`) |

## Session Resources

| Method   | Path                                                    | Operation        | Description                              |
| -------- | ------------------------------------------------------- | ---------------- | ---------------------------------------- |
| `GET` | `/v1/sessions/{session_id}/resources` | ListResources | List resources attached to session |
| `POST` | `/v1/sessions/{session_id}/resources` | AddResource | Attach `file` or `github_repository` resource (SDK method: `add`, not `create`). `memory_store` resources attach at session-create time only. Self-hosted environments accept **only** `memory_store` (at create); `file` / `github_repository` are rejected there. |
| `GET` | `/v1/sessions/{session_id}/resources/{resource_id}` | GetResource | Get a single resource |
| `POST` | `/v1/sessions/{session_id}/resources/{resource_id}` | UpdateResource | Update resource |
| `DELETE` | `/v1/sessions/{session_id}/resources/{resource_id}` | DeleteResource | Remove resource from session |

## Environments

| Method   | Path                                                             | Operation            | Description                         |
| -------- | ---------------------------------------------------------------- | -------------------- | ----------------------------------- |
| `POST`   | `/v1/environments`                                     | CreateEnvironment    | Create environment                  |
| `GET`    | `/v1/environments`                                     | ListEnvironments     | List environments                   |
| `GET`    | `/v1/environments/{environment_id}`                    | GetEnvironment       | Get environment details             |
| `POST`   | `/v1/environments/{environment_id}`                    | UpdateEnvironment    | Update environment                  |
| `DELETE` | `/v1/environments/{environment_id}`                    | DeleteEnvironment    | Delete environment. Returns 204. |
| `POST`   | `/v1/environments/{environment_id}/archive`            | ArchiveEnvironment   | Archive environment. Makes it **read-only**; existing sessions continue, new sessions cannot reference it. No unarchive - this is the terminal state. |
| `GET`    | `/v1/environments/{environment_id}/work/stats`         | WorkQueueStats       | Self-hosted work-queue depth/pending/workers. `x-api-key` auth. See `shared/managed-agents-self-hosted-sandboxes.md`. |
| `POST`   | `/v1/environments/{environment_id}/work/{work_id}/stop` | StopWork            | Self-hosted: stop a claimed work item. `x-api-key` auth. |

For `type: "self_hosted"`, `config` is the bare `{"type": "self_hosted"}` - `networking` and `packages` do not apply. (With `limited` networking, `allowed_hosts` also applies to `web_search` / `web_fetch`; `unrestricted` networking and self-hosted environments do not limit them. In both environment types they can be turned off (`enabled: false`) or restricted per-tool with `allowed_domains` / `blocked_domains` in the agent toolset; see `shared/managed-agents-tools.md`.)

## Deployments

Scheduled deployments (`depl_` IDs) run an agent on a recurring cron schedule - each firing creates a session. See `shared/managed-agents-scheduled-deployments.md` for the conceptual guide (cron/DST semantics, failure behavior, lifecycle).

| Method   | Path                                             | Operation        | Description                              |
| -------- | ------------------------------------------------ | ---------------- | ---------------------------------------- |
| `POST`   | `/v1/deployments`                                | CreateDeployment | Create a scheduled deployment            |
| `POST`   | `/v1/deployments/{deployment_id}`                | UpdateDeployment | Update deployment configuration (see `shared/managed-agents-scheduled-deployments.md`) |
| `POST`   | `/v1/deployments/{deployment_id}/pause`          | PauseDeployment  | Suppress scheduled triggers (reversible; manual runs still allowed) |
| `POST`   | `/v1/deployments/{deployment_id}/unpause`        | UnpauseDeployment | Resume from the next occurrence (no backfill) |
| `POST`   | `/v1/deployments/{deployment_id}/archive`        | ArchiveDeployment | **Terminal** - schedule stops, deployment becomes immutable |
| `POST`   | `/v1/deployments/{deployment_id}/run`            | RunDeployment    | Trigger a manual run immediately (`trigger_context.type: "manual"`); works while paused |

## Deployment Runs

Each trigger attempt (scheduled or manual) writes a `deployment_run` record (`drun_` IDs) carrying either the created `session_id` or an `error.type` (for example `environment_archived_error`, `agent_archived_error`, `vault_not_found_error`, `session_rate_limited_error`).

| Method   | Path                                             | Operation        | Description                              |
| -------- | ------------------------------------------------ | ---------------- | ---------------------------------------- |
| `GET`    | `/v1/deployment_runs?deployment_id=...`          | ListDeploymentRuns | List runs for a deployment (paginated; filter failures with `has_error=true`) |
| `GET`    | `/v1/deployment_runs/{deployment_run_id}`        | GetDeploymentRun   | Retrieve a single run by ID (a `deployment_run.*` webhook event carries this as `data.deployment_run_id`) |

## Vaults

Vaults store credentials that Anthropic manages on your behalf - MCP credentials (OAuth with auto-refresh, or static bearer tokens) and `environment_variable` credentials substituted into outbound requests at egress. Attach to sessions via `vault_ids`. See `managed-agents-tools.md` §Vaults for the conceptual guide and credential shapes.

| Method   | Path                                             | Operation        | Description                              |
| -------- | ------------------------------------------------ | ---------------- | ---------------------------------------- |
| `POST`   | `/v1/vaults`                                     | CreateVault      | Create a vault                           |
| `GET`    | `/v1/vaults`                                     | ListVaults       | List vaults                              |
| `GET`    | `/v1/vaults/{vault_id}`                          | GetVault         | Get vault details                        |
| `POST`   | `/v1/vaults/{vault_id}`                          | UpdateVault      | Update vault                             |
| `DELETE` | `/v1/vaults/{vault_id}`                          | DeleteVault      | Delete vault                             |
| `POST`   | `/v1/vaults/{vault_id}/archive`                  | ArchiveVault     | Archive vault                            |

## Credentials

Credentials are individual secrets stored inside a vault.

| Method   | Path                                                              | Operation          | Description                  |
| -------- | ----------------------------------------------------------------- | ------------------ | ---------------------------- |
| `POST`   | `/v1/vaults/{vault_id}/credentials`                               | CreateCredential   | Create a credential          |
| `GET`    | `/v1/vaults/{vault_id}/credentials`                               | ListCredentials    | List credentials in vault    |
| `GET`    | `/v1/vaults/{vault_id}/credentials/{credential_id}`               | GetCredential      | Get credential metadata      |
| `POST`   | `/v1/vaults/{vault_id}/credentials/{credential_id}`               | UpdateCredential   | Update credential            |
| `DELETE` | `/v1/vaults/{vault_id}/credentials/{credential_id}`               | DeleteCredential   | Delete credential            |
| `POST`   | `/v1/vaults/{vault_id}/credentials/{credential_id}/archive`       | ArchiveCredential  | Archive credential           |
| `POST`   | `/v1/vaults/{vault_id}/credentials/{credential_id}/mcp_oauth_validate` | McpOauthValidate | Validate an MCP OAuth credential |

## Memory Stores

Workspace-scoped persistent memory that survives across sessions. Attach to a session via a `{"type": "memory_store", "memory_store_id": ...}` entry in `resources[]` (session-create time only). See `shared/managed-agents-memory.md` for the conceptual guide, the FUSE-mount agent interface, preconditions, and versioning.

| Method   | Path                                             | Operation          | Description                              |
| -------- | ------------------------------------------------ | ------------------ | ---------------------------------------- |
| `POST`   | `/v1/memory_stores`                              | CreateMemoryStore  | Create a store (`name`, `description`, `metadata`) |
| `GET`    | `/v1/memory_stores`                              | ListMemoryStores   | List stores (`include_archived`, `created_at_{gte,lte}`) |
| `GET`    | `/v1/memory_stores/{memory_store_id}`            | GetMemoryStore     | Get store details                        |
| `POST`   | `/v1/memory_stores/{memory_store_id}`            | UpdateMemoryStore  | Update store                             |
| `DELETE` | `/v1/memory_stores/{memory_store_id}`            | DeleteMemoryStore  | Delete store                             |
| `POST`   | `/v1/memory_stores/{memory_store_id}/archive`    | ArchiveMemoryStore | Archive store. An archived store can't be attached to new sessions or written to; API reads, deletes, and redaction still work. No unarchive. See `shared/managed-agents-memory.md`. |

## Memories

Individual text documents inside a store (<= 100KB each). `create` creates at a `path` and returns `409` (`memory_path_conflict_error`, with `conflicting_memory_id`) if the path is occupied; `update` mutates by `mem_...` ID (rename and/or content). Only `update` accepts a `precondition` (`{"type": "content_sha256", "content_sha256": ...}`) - on mismatch returns `409` (`memory_precondition_failed_error`). List endpoints accept `view: "basic"|"full"` (controls whether `content` is populated; `retrieve` defaults to `full`).

| Method   | Path                                                              | Operation      | Description                              |
| -------- | ----------------------------------------------------------------- | -------------- | ---------------------------------------- |
| `GET`    | `/v1/memory_stores/{memory_store_id}/memories`                    | ListMemories   | Returns `Memory \| MemoryPrefix`; filter by `path_prefix`, `depth` |
| `POST`   | `/v1/memory_stores/{memory_store_id}/memories`                    | CreateMemory   | Create at `path` (SDK: `memories.create`); `409 memory_path_conflict_error` if occupied |
| `GET`    | `/v1/memory_stores/{memory_store_id}/memories/{memory_id}`        | GetMemory      | Read one memory (defaults to `view="full"`) |
| `POST`   | `/v1/memory_stores/{memory_store_id}/memories/{memory_id}`        | UpdateMemory   | Change `content`, `path`, or both by ID; optional `precondition` |
| `DELETE` | `/v1/memory_stores/{memory_store_id}/memories/{memory_id}`        | DeleteMemory   | Delete (optional `expected_content_sha256`) |

## Memory Versions

Immutable per-mutation snapshots (`memver_...`) - the audit and rollback surface. `operation` in `created` / `modified` / `deleted`.

| Method   | Path                                                                          | Operation             | Description                              |
| -------- | ----------------------------------------------------------------------------- | --------------------- | ---------------------------------------- |
| `GET`    | `/v1/memory_stores/{memory_store_id}/memory_versions`                         | ListMemoryVersions    | Newest-first; filter by `memory_id`, `operation`, `session_id`, `api_key_id`, `created_at_{gte,lte}` |
| `GET`    | `/v1/memory_stores/{memory_store_id}/memory_versions/{version_id}`            | GetMemoryVersion      | List fields + full `content`             |
| `POST`   | `/v1/memory_stores/{memory_store_id}/memory_versions/{version_id}/redact`     | RedactMemoryVersion   | Clear `content`/`content_sha256`/`content_size_bytes`/`path`; preserve actor + timestamps |

## Files

| Method   | Path                                             | Operation        | Description                              |
| -------- | ------------------------------------------------ | ---------------- | ---------------------------------------- |
| `POST`   | `/v1/files`                            | UploadFile       | Upload a file                            |
| `GET`    | `/v1/files`                            | ListFiles        | List files                               |
| `GET`    | `/v1/files/{file_id}`                  | GetFile          | Get file metadata (SDK method: `retrieve_metadata`) |
| `GET`    | `/v1/files/{file_id}/content`          | DownloadFile     | Download file content                    |
| `DELETE` | `/v1/files/{file_id}`                  | DeleteFile       | Delete a file                            |

## Skills

| Method   | Path                                                            | Operation          | Description                  |
| -------- | --------------------------------------------------------------- | ------------------ | ---------------------------- |
| `POST`   | `/v1/skills`                                          | CreateSkill        | Create a skill               |
| `GET`    | `/v1/skills`                                          | ListSkills         | List skills                  |
| `GET`    | `/v1/skills/{skill_id}`                               | GetSkill           | Get skill details            |
| `DELETE` | `/v1/skills/{skill_id}`                               | DeleteSkill        | Delete a skill               |
| `POST`   | `/v1/skills/{skill_id}/versions`                      | CreateVersion      | Create skill version         |
| `GET`    | `/v1/skills/{skill_id}/versions`                      | ListVersions       | List skill versions          |
| `GET`    | `/v1/skills/{skill_id}/versions/{version}`            | GetVersion         | Get skill version            |
| `DELETE` | `/v1/skills/{skill_id}/versions/{version}`            | DeleteVersion      | Delete skill version         |

---

## Request/Response Schema Quick Reference

### CreateAgent Request Body

**Always start here.** `model`, `system`, `tools`, `mcp_servers`, `skills` are top-level fields on this object.

```json
{
  "name": "string (required, 1-256 chars)",
  "model": "claude-opus-5-6 (required - bare string, or {id, speed?, effort?, inference_geo?} object)",
  "description": "string (optional, up to 2048 chars)",
  "system": "string (optional, up to 100,000 chars)",
  "tools": [
    {
      "type": "agent_toolset_20260401",
      "default_config": { "permission_policy": { "type": "auto" } },
      "configs": [
        { "name": "web_fetch", "enabled": false },
        { "name": "web_search", "enabled": false }
      ]
    }
  ],
  "skills": [
    { "type": "anthropic", "skill_id": "xlsx" },
    { "type": "custom", "skill_id": "skill_abc123", "version": "1" }
  ],
  "mcp_servers": [
    {
      "type": "url",
      "name": "github",
      "url": "https://api.githubcopilot.com/mcp/"
    }
  ],
  "multiagent": {
    "type": "multiagent_20261001",
    "subagents": {
      "type": "enabled",
      "predefined_agents": [
        "agent_abc123",
        { "type": "agent", "id": "agent_def456", "version": 4 },
        { "type": "self" }
      ]
    },
    "workflows": { "type": "enabled" }
  },
  "metadata": {
    "key": "value (max 16 pairs, keys <=64 chars, values <=512 chars)"
  }
}
```

> Limits: `tools` max 256, `skills` max 500, `mcp_servers` max 20 (unique names). `multiagent` is `{type:"multiagent_20261001", workflows?, subagents?, advisor?}` - see `shared/managed-agents-multiagent.md` (an existing agent can have the older `coordinator` type: § Declare the roster on the coordinator -> Moving off the `coordinator` type). Each member is `{type:"enabled"}` or `{type:"disabled"}`; enabled `workflows` and `subagents` each take optional `predefined_agents` (up to 20 entries: string ID | `{type:"agent",id,version?}` | `{type:"self"}`) and `inline_agents` (`{type:"enabled"}` or `{type:"disabled"}`, default enabled; disabled with an empty list is a 400), enabled `advisor` requires `model`; `workflows` and `subagents` default to enabled, `advisor` to disabled (§ Dynamic workflows).

### CreateSession Request Body

```json
{
  "agent": "agent_abc123 (required - string shorthand for latest version, or {type: \"agent\", id, version} object)",
  "environment_id": "env_abc123 (required)",
  "async_tools": { "type": "enabled" },
  "title": "string (optional)",
  "resources": [
    {
      "type": "github_repository",
      "url": "https://github.com/owner/repo (required)",
      "authorization_token": "ghp_... (required)",
      "mount_path": "/workspace/repo (optional - defaults to /workspace/<repo-name>)",
      "checkout": { "type": "branch", "name": "main" }
    }
  ],
  "initial_events": [
    { "type": "user.message", "content": [{ "type": "text", "text": "Review the auth module." }] }
  ],
  "vault_ids": ["vlt_abc123 (optional - vault credentials: MCP auth + environment variables)"],
  "budget": {
    "type": "limit",
    "max_list_cost": { "amount": "2500", "currency": "USD" }
  },
  "metadata": {
    "key": "value"
  }
}
```

> The `agent` field accepts a string ID, `{type: "agent", id, version}`, or `{type: "agent_with_overrides", id, version?, ...}` for session-local overrides of `model`/`system`/`tools`/`mcp_servers`/`skills`. Outside the overrides form, those fields live on the agent, not here. An `effort` inside a `model` override is applied (the agent's own `effort` isn't carried over, and a `model` override without `effort` runs at that model's default effort level). An `inference_geo` inside a `model` override **is** applied (omitting it clears the agent's pin for this session).
>
> **`budget`** (optional, create-only) is a hard dollar cap on the session's list-priced spend; `amount` is an integer string in minor units (cents - `"2500"` = $25.00), `USD` only. It can be changed or removed later via session update, never added. See `shared/managed-agents-core.md` -> Session budgets.
>
> **`initial_events`** (optional, max 50) sends events at creation and starts the agent loop in the same call. Only `user.message` and `user.define_outcome` are accepted - no `system.message`, and none of the tool-result kinds. Validation is all-or-nothing. See `shared/managed-agents-core.md` -> Seeding a session with `initial_events`.
>
> **`checkout`** accepts `{type: "branch", name: "..."}` or `{type: "commit", sha: "..."}`. Omit for the repo's default branch.

### CreateEnvironment Request Body

```json
{
  "name": "string (required)",
  "description": "string (optional)",
  "config": {
    "type": "cloud | self_hosted",
    "networking": {
      "type": "unrestricted | limited (union - see SDK types)"
    },
    "packages": { }
  },
  "metadata": { "key": "value" }
}
```

### CreateDeployment Request Body

```json
{
  "name": "Weekly compliance scan",
  "agent": "agent_abc123 (required - same shapes as CreateSession)",
  "environment_id": "env_abc123 (required)",
  "async_tools": { "type": "enabled" },
  "initial_events": [
    { "type": "user.message", "content": [{ "type": "text", "text": "Run the weekly compliance scan." }] }
  ],
  "schedule": {
    "type": "cron",
    "expression": "0 20 * * 5",
    "timezone": "America/New_York"
  }
}
```

> Optional session config (`resources`, `vault_ids`, etc.) is supported the same way as on CreateSession, including `budget` - copied onto each fired session; unlike a session's, it can be added where none exists and re-added after clearing (see `shared/managed-agents-scheduled-deployments.md` § Deployment budgets). Response includes `status`, `paused_reason`, and `schedule.upcoming_runs_at` (next fire times). See `shared/managed-agents-scheduled-deployments.md`.

### SendEvents Request Body

```json
{
  "events": [
    {
      "type": "user.message",
      "content": [
        {
          "type": "text",
          "text": "Hello"
        }
      ]
    }
  ]
}
```

> `system.message` events (append system-level context for this turn and later ones) use the same envelope with `type: "system.message"` - supported on Claude Fable 5.2, Claude Mythos 5.2, Claude Fable 5.1, Claude Mythos 5.1, Claude Fable 5, Claude Mythos 5, Claude Opus 4.8 and later, Claude Sonnet 5.5 and later, and Claude Haiku 5.5 (not Claude Sonnet 5), checked against the agent's *primary* model only; see `shared/managed-agents-events.md` § Adding system context mid-session.

### Define Outcome Event

```json
{
  "type": "user.define_outcome",
  "description": "Build a DCF model for Costco in .xlsx",
  "rubric": { "type": "file", "file_id": "file_01..." },
  "max_iterations": 5
}
```

> `rubric` is required: `{type: "text", content}` or `{type: "file", file_id}`. `max_iterations` default 3, max 20. Echoed back with `outcome_id` + `processed_at`. See `shared/managed-agents-outcomes.md`.

### Tool Result Event

```json
{
  "type": "user.custom_tool_result",
  "custom_tool_use_id": "sevt_abc123",
  "content": [{ "type": "text", "text": "Result data" }],
  "is_error": false
}
```

---

## Error Handling

Managed Agents endpoints use the standard Anthropic API error format. Errors are returned with an HTTP status code and a JSON body containing `type`, `error`, and `request_id`:

```json
{
  "type": "error",
  "error": {
    "type": "invalid_request_error",
    "message": "Description of what went wrong"
  },
  "request_id": "req_011CRv1W3XQ8XpFikNYG7RnE"
}
```

Include the `request_id` when reporting issues to Anthropic - it lets us trace the request end-to-end. The inner `error.type` is one of the following:

| Status | Error type | Description |
|---|---|---|
| 400 | `invalid_request_error` | The request was malformed or missing required parameters |
| 401 | `authentication_error` | Invalid or missing API key |
| 403 | `permission_error` | The API key doesn't have permission for this operation |
| 404 | `not_found_error` | The requested resource doesn't exist |
| 409 | `conflict_error` | The request conflicts with the resource's current state (e.g., updating an agent with a stale `version`) |
| 413 | `request_too_large` | The request body exceeds the maximum allowed size |
| 429 | `rate_limit_error` | Too many requests - check rate limit headers for retry timing |
| 500 | `api_error` | An internal server error occurred |
| 529 | `overloaded_error` | The service is temporarily overloaded - retry with backoff |

Detect a conflict by HTTP status 409, never by `message`, whose text can change.

---

## Pagination

Most Managed Agents list endpoints use the `page` / `next_page` cursor scheme:

| Field | Where | Notes |
|---|---|---|
| `limit` | query | Max items per page |
| `page` | query | Opaque cursor from a previous response - pass a `next_page` or `prev_page` value here |
| `order` | query | `asc` / `desc` on endpoints that support sorting. A cursor encodes the `order` of the request that produced it - reusing it with a different `order` returns 400. Other params (filters, `limit`) can change between paginated requests. |
| `next_page` | response | Cursor for the next page; `null` when there are no more results |
| `prev_page` | response | Cursor for the previous page on endpoints that support backward pagination - currently **only `GET /v1/sessions`**. `null` on the first page. On endpoints that don't support it, the field is **absent** (not `null`). |

Every SDK exposes an auto-paginating iterator that follows `next_page`. In Python and TypeScript, iterate the list result directly; the other SDKs expose the iterator via a separate method (iterating the plain list result returns one page). SDK auto-pagination is **forward-only** - to go back a page, read `prev_page` from the response and pass it back as the `page` parameter yourself.

> Warning: Some endpoints use a **different** cursor scheme: Message Batches, Models, and several Admin API endpoints take `after_id`/`before_id` and return `has_more`/`first_id`/`last_id` instead of `page`/`next_page`. Some `page`-scheme endpoints also return a `has_more` boolean alongside `next_page`. Check the endpoint's reference page for its exact pagination fields.

---

## Rate Limits

Managed Agents endpoints have per-organization request-per-minute (RPM) limits, separate from your [Messages API token limits](https://platform.claude.com/docs/en/api/rate-limits). Model inference inside a session still draws from your organization's standard ITPM/OTPM limits.

| Endpoint group | Scope | RPM | Max concurrent |
|---|---|---|---|
| Create operations (Agents, Sessions, Vaults) | organization | 300 | - |
| All other operations (Agents, Sessions, Vaults) | organization | 600 | - |
| All operations (Environments) | organization | 60 | 5 |

Files and Skills endpoints use the standard tier-based [rate limits](https://platform.claude.com/docs/en/api/rate-limits).

When a limit is exceeded the API returns `429` with a `rate_limit_error` (see [Error Handling](#error-handling) for the response envelope) and a `retry-after` header indicating how many seconds to wait before retrying. The Anthropic SDK reads this header and retries automatically.
