# Managed Agents - Common Client Patterns

Patterns you'll write on the client side when driving a Managed Agent session, grounded in working SDK examples.

Code samples are TypeScript - other languages follow the same shape; see `{lang}/managed-agents/README.md` (cURL: `curl/managed-agents.md`) for equivalents.

---

## 1. Lossless stream reconnect

**Problem:** SSE has no replay. If the connection drops mid-session, a naive reconnect re-opens the stream from "now" and you silently miss every event emitted in between.

**Solution:** on reconnect, fetch the full event history via `events.list()` *before* consuming the live stream, and dedupe on event ID as the live stream catches up.

```ts
const seenEventIds = new Set<string>()
const stream = await client.beta.sessions.events.stream(session.id)

// Stream is now open and buffering server-side. Read history first.
for await (const event of client.beta.sessions.events.list(session.id)) {
  if (!event.processed_at) continue // still queued: the stream sends it once it's processed
  seenEventIds.add(event.id)
  handle(event)
}

// Tail the live stream. Dedupe only gates handle() - terminal checks must run
// even for already-seen events, or a terminal event that was in the history
// response gets skipped by `continue` and the loop never exits.
for await (const event of stream) {
  if (!('id' in event)) continue // live previews have no id
  if (!seenEventIds.has(event.id)) {
    seenEventIds.add(event.id)
    handle(event)
  }
  if (event.type === 'session.status_terminated') break
  if (event.type === 'session.status_idle' && event.stop_reason.type !== 'requires_action') break
}
```

Run this again whenever the stream throws or ends before one of the two breaks: the server can end a quiet stream with no error. A session status of `idle` alone doesn't mean the turn is over, so go by the `stop_reason` of the latest idle event. Don't start a call from the history that has a result or that your own record shows you started, and answer the rest; with async tools, see `shared/managed-agents-async-tools.md` -> Reconnecting.

---

## 2. `processed_at` - queued vs processed

Every event on the stream carries `processed_at` (ISO 8601), set when the event finishes processing. For client-sent events (`user.message`, `user.interrupt`) it's `null` while the event is queued behind earlier ones, and populated once the agent processes it - so the same event appears on the stream twice, once with `null` and once with a timestamp. (Exception: a `user.interrupt` sent while the session is paused at its budget is accepted and ignored - it never appears at all; see `shared/managed-agents-events.md` § Reaching a session budget.)

**Three event types skip the queued phase:** `user.define_outcome`, `user.custom_tool_result`, and `user.tool_result` are processed on receipt and echoed back with `processed_at` already populated. A pending -> acknowledged UI that assumes "first sighting is always `null`" will never clear for these - treat a populated `processed_at` on first sighting as immediately acknowledged.

```ts
for await (const event of stream) {
  if (event.type === 'user.message') {
    if (event.processed_at == null) onQueued(event.id)
    else onProcessed(event.id, event.processed_at)
  }
}
```

Use this to drive pending -> acknowledged UI state for anything you send. How you map a locally-rendered optimistic message to the server-assigned `event.id` is application-specific (typically via the return value of `events.send()` or FIFO ordering).

---

## 3. Interrupt a running session

Send `user.interrupt` as a normal event. The session keeps running until it reaches a safe boundary, then goes idle.

```ts
await client.beta.sessions.events.send(session.id, {
  events: [{ type: 'user.interrupt' }],
})

// Drain until the session is truly done - see Pattern 5 for the full gate.
for await (const event of stream) {
  if (event.type === 'session.status_terminated') break
  if (
    event.type === 'session.status_idle' &&
    event.stop_reason.type !== 'requires_action'
  ) break
}
```

Reference: `interrupt.ts` - sends the interrupt the moment it sees `span.model_request_start`, drains to idle, then verifies via `sessions.retrieve()`.

---

## 4. `tool_confirmation` round-trip

When a call evaluates to `ask` - the tool has `permission_policy: { type: 'always_ask' }`, or it has `{ type: 'auto' }` and the server reached no determination - the `agent.tool_use` / `agent.mcp_tool_use` / `agent.custom_tool_use` event carries `evaluated_permission === 'ask'` and the session goes idle waiting for a decision (with async tools, only the call waits, and the idle might not come: `shared/managed-agents-async-tools.md`). Respond with `user.tool_confirmation`.

```ts
for await (const event of stream) {
  if (
    (event.type === 'agent.tool_use' || event.type === 'agent.mcp_tool_use' || event.type === 'agent.custom_tool_use') &&
    event.evaluated_permission === 'ask'
  ) {
    await client.beta.sessions.events.send(session.id, {
      events: [{
        type: 'user.tool_confirmation',
        tool_use_id: event.id,         // not a toolu_ id - use event.id
        result: (await approve(event)) ? 'allow' : 'deny', // you write approve(): ask a person or apply your own rule; deny when unattended
        // deny_message: '...',        // optional, only with result: 'deny'
      }],
    })
  }
}
```

Key points:
- `tool_use_id` is `event.id` (typically `sevt_...`), **not** a `toolu_...` ID.
- `result` is `'allow' | 'deny'`. Use `deny_message` to tell the model *why* you denied - it gets surfaced back to the agent.
- Multiple pending tools: respond once per tool-use event with `evaluated_permission === 'ask'`.
- A custom tool's call that you allow is still yours to run: `shared/managed-agents-tools.md` § Custom Tools.
- Gate on `evaluated_permission === 'ask'`, not on the policy you configured - it covers `always_ask` and `auto`-indeterminate alike. Calls the server **denies** under `auto` (`evaluated_permission === 'deny'`, `evaluation.evaluated_permission.reason_code` `'high_risk'` or `'indeterminate'`) never enter this flow: the agent gets an error tool result and the session keeps running; sending a confirmation for one is a 400.
- Log `event.evaluation` for audit (`type` + `reason_code`), and tolerate a `type` or `reason_code` you don't recognize - branch on known values, pass unknown ones through.

Reference: `tool-permissions.ts`.

---

## 5. Correct idle-break gate

Do not break on `session.status_idle` alone. The session goes idle transiently - e.g. between parallel tool executions, while waiting for a `user.tool_confirmation`, or while awaiting a `user.custom_tool_result`. Break when idle with a non-`requires_action` `stop_reason` (terminal, or `budget_reached` - resumable only by a budget update, so break unless you intend to change or remove the budget), or on `session.status_terminated`.

```ts
for await (const event of stream) {
  handle(event)
  if (event.type === 'session.status_terminated') break
  if (event.type === 'session.status_idle') {
    if (event.stop_reason.type === 'requires_action') continue // waiting on you - handle it
    break // end_turn, retries_exhausted, or budget_reached - see list below
  }
}
```

`stop_reason.type` values on `session.status_idle`:
- `requires_action` - agent is waiting on a client-side event (tool confirmation, custom tool result). Handle it, don't break. **Self-hosted exception:** if the session went `requires_action`-idle with no pending `agent.tool_use` / `agent.mcp_tool_use` (`ask`) or `agent.custom_tool_use` to answer, the worker failed the claimed work item (typically a memory-store mount error, logged only on the worker host). Don't `continue` forever on that - surface it, fix the host, and send `user.interrupt` to re-queue the work (`shared/managed-agents-self-hosted-sandboxes.md` § Memory stores -> Troubleshooting).
- `retries_exhausted` - terminal failure. Break, then check `sessions.retrieve()` for the error state.
- `end_turn` - normal completion.
- `budget_reached` - the session hit its spend cap and paused. Not terminal and not resumable by any event: change (typically raise) or remove the session's `budget` to resume, or treat it as done. A `session.usage` event with the final cost immediately precedes this idle. See `shared/managed-agents-core.md` § Session budgets.

---

## 6. Post-idle status-write race

The SSE stream emits `session.status_idle` slightly before the session's queryable status reflects it. Clients that break on idle and immediately call `sessions.delete()` or `sessions.archive()` will intermittently 400 with "cannot delete/archive while running."

If the user asked you to delete or archive the session, poll first:

```ts
let s
for (let i = 0; i < 10; i++) {
  s = await client.beta.sessions.retrieve(session.id)
  if (s.status !== 'running') break
  await new Promise(r => setTimeout(r, 200))
}
if (s?.status !== 'running') {
  await client.beta.sessions.archive(session.id)
} // else: still running after 2s - don't archive, let it settle or escalate
```

While a workflow run is open, the status is not enough: an archive or a delete might return a 400 even when the session is `idle`, and an archive that succeeds ends the run. Before either, ask the agent to stop its runs, or wait until each run has ended (`shared/managed-agents-multiagent.md` § While a run is open).

---

## 7. Stream-first, then send

Always open the stream **before** sending the kickoff event. Otherwise the agent may process the event and emit the first events before your consumer is attached, and you'll miss them.

```ts
const stream = await client.beta.sessions.events.stream(session.id)
await client.beta.sessions.events.send(session.id, {
  events: [{ type: 'user.message', content: [{ type: 'text', text: 'Hello' }] }],
})
for await (const event of stream) { /* ... */ }
```

---

## 8. File-mount gotchas

**The mounted resource has a different `file_id` than the file you uploaded.** Session creation makes a session-scoped copy.

```ts
const uploaded = await client.beta.files.upload({ file })
// uploaded.id         -> the original file
const session = await client.beta.sessions.create({
  /* ... */
  resources: [{ type: 'file', file_id: uploaded.id, mount_path: '/data.csv' }],
})
// session.resources[0].file_id !== uploaded.id  <- different IDs
```

The original stays until you delete it (`files.delete(uploaded.id)`); the session-scoped copy is garbage-collected with the session. `mount_path` must be absolute - see `shared/managed-agents-environments.md`.

---

## 9. Secrets for non-MCP APIs and CLIs - keep them host-side via custom tools

**Problem:** you want the agent to call a third-party API or run a CLI that needs a secret (API key, token, service-account credential), but you can't or don't want to hand the secret to a vault.

**First check:** for cloud environments, the first-class answer is now a vault `environment_variable` credential - the agent's shell sees an opaque placeholder and the real secret is substituted at egress. See `shared/managed-agents-tools.md` -> Vaults. Use this pattern instead when that doesn't fit: **self-hosted sandboxes** (env-var credentials not yet supported there), clients that reject the placeholder via local format validation, secrets that must never leave your infrastructure, or calls that need host-side binaries.

**Solution:** move the authenticated call to your side. Declare a custom tool on the agent; when the agent emits an allowed `agent.custom_tool_use`, your orchestrator (the process reading the SSE stream) executes the call with its own credentials and responds with `user.custom_tool_result`. The container never sees the key.

```ts
// Agent template: declare the tool, no credentials
tools: [{ type: 'custom', name: 'linear_graphql', input_schema: { /* query, vars */ } }]

// Orchestrator: handle the call with host-side creds
for await (const event of stream) {
  // 'allow' only. For 'ask' and 'deny', see shared/managed-agents-tools.md § Custom Tools
  if (event.type === 'agent.custom_tool_use' && event.name === 'linear_graphql' && event.evaluated_permission === 'allow') {
    const result = await linear.request(event.input.query, event.input.vars) // host's key
    await client.beta.sessions.events.send(session.id, {
      events: [{
        type: 'user.custom_tool_result',
        custom_tool_use_id: event.id,
        content: [{ type: 'text', text: JSON.stringify(result) }],
      }],
    })
  }
}
```

Same shape works for `gh` CLI, local eval scripts, or anything else that needs host-side auth or binaries.

**Security note:** this does not expose a public endpoint. `agent.custom_tool_use` arrives on the SSE stream your orchestrator already holds open with your Anthropic API key, and `user.custom_tool_result` goes back via `events.send()` under the same key. Your orchestrator is a client, not a server - nothing unauthenticated is listening.

**Do not embed API keys in the system prompt or user messages as a workaround.** Prompts and messages are stored in the session's event history, returned by `events.list()`, and included in compaction summaries - a secret placed there is durably persisted and readable via the API for the life of the session.
