# Managed Agents - Core Concepts

## Architecture

Managed Agents is built around four core concepts:

| Concept | Endpoint | What it is |
|---|---|---|
| **Agent** | `/v1/agents` | A persisted, versioned object defining the agent's capabilities and persona: model, system prompt, tools, MCP servers, skills. **Must be created before starting a session.** See the Agents section below. |
| **Session** | `/v1/sessions` | A stateful interaction with an agent. References a pre-created agent by ID + an environment + initial instructions. Produces an event stream. |
| **Environment** | `/v1/environments` | A template defining the configuration for container provisioning. |
| **Container** | N/A | An isolated compute instance where the agent's **tools** execute (bash, file ops, code). The agent loop does not run here - it runs on Anthropic's orchestration layer and acts on the container via tool calls. |

```
                       +-------------------------------------+
                       |  Anthropic orchestration layer      |
Agent (config) ------->|  (agent loop: Claude + tool calls)  |
                       +--------------+----------------------+
                                      | tool calls
                                      v
Environment (template) --> Container (tool execution workspace)
                                 |
                         Session -+
                                 +-- Resources (files, repos, memory stores - attached at startup)
                                 +-- Vault IDs (MCP credential references)
                                 +-- Conversation (event stream in/out)
```

> **Agent creation is a prerequisite.** Sessions reference a pre-created agent by ID - `model`/`system`/`tools` are set on the agent object; a session can override them for that session only (§ Override agent configuration for a session). Every flow starts with `POST /v1/agents`.

---

## Session Lifecycle

```
rescheduling -> running <-> idle -> terminated
```

| Status         | Description                                                        |
| -------------- | ------------------------------------------------------------------ |
| `idle` | Agent has finished the current task, and is awaiting input. It's either waiting for input to continue working via a `user.message`, blocked awaiting a `user.custom_tool_result` or `user.tool_confirmation`, or paused because the session budget cap was reached. The `stop_reason` attached contains more information about why the Agent has stopped working. |
| `running` | Session has starting running, and the Agent is actively doing work. |
| `rescheduling` | Session is (re)scheduling after a retryable error has occurred, ready to be picked up by the orchestration system. |
| `terminated` | Session has ended and is in an irreversible, unusable state - **either on completion or because of an unrecoverable error**. Terminated does not by itself mean failure; fetch the session to tell the two apart. |

- Events can be sent when the session is `running` or `idle`. Messages are queued and processed in order. Exceptions: a session waiting on you (`stop_reason: requires_action`) or paused at its budget (`budget_reached`) accepts only **settle events** - events that resolve work already in progress (`user.tool_confirmation`, `user.tool_result`, `user.custom_tool_result`, `user.interrupt`) rather than starting new work - see § Session budgets. With async tools (`shared/managed-agents-async-tools.md`), a session waiting on you usually accepts a `user.message` too.
- The agent transitions `idle -> running` when it receives a new event, then back to `idle` when done.
- Errors surface as `session.error` events in the stream, not as a status value.

Every session has a live trace view in the Anthropic Console at `https://platform.claude.com/workspaces/{workspace}/agents/sessions/{session_id}`. Print this URL immediately after creating a session so the user can watch tool calls and messages stream in real time. **`{workspace}` is the workspace the API key belongs to** - use `default` only when that's the org's Default workspace. The session response does **not** include a workspace field and the Console has no workspace-agnostic session route, so for non-default workspaces substitute the workspace's ID (visible in the Console URL bar, or expose it as a config value alongside the API key). A `default` link to a session that lives in another workspace lands on a **"Session not found"** page - the **Search workspaces** button there will locate it, but it is not an automatic redirect.

### Built-in session features

- **Context compaction** - if you approach max context, the API automatically condenses session history to keep the interaction going
- **Prompt caching** - historical repeated tokens are cached, reducing processing time and cost
- **Extended thinking** - on by default; `agent.thinking` events signal thinking progress and carry no thinking content

### Session operations

| Operation | Notes |
|---|---|
| List / fetch | Paginated list or single resource by ID |
| Update | `title`, `metadata`, and the session-local `agent.tools`/`agent.mcp_servers` can be overridden (see § Updating the agent configuration mid-session). `budget` can only be changed or removed (see § Session budgets). `vault_ids` is create-only - update requests setting it are rejected. |
| Archive | Session becomes **read-only**. Not reversible. |
| Delete | Permanently deletes session, event history, container, and checkpoints. |

These are ops/inspection calls - typically made from a terminal, not application code. From the shell (see `shared/anthropic-cli.md`):

```sh
ant beta:sessions list --transform '{id,title,status,created_at}' --format jsonl
ant beta:sessions retrieve --session-id "$SID"
ant beta:sessions:events stream --session-id "$SID" --format yaml   # watch events live
ant beta:sessions archive  --session-id "$SID"
ant beta:sessions delete   --session-id "$SID"
```

---

## Sessions

A session is a running agent instance inside an environment.

### Session Object

Key fields returned by the API:

| Field           | Type     | Description                                         |
| --------------- | -------- | --------------------------------------------------- |
| `type` | string | Always `"session"` |
| `id` | string | Unique session ID |
| `title` | string | Human-readable title |
| `status` | string | `idle`, `running`, `rescheduling`, `terminated` |
| `created_at` | string | ISO 8601 timestamp |
| `updated_at` | string | ISO 8601 timestamp |
| `archived_at` | string | ISO 8601 timestamp (nullable) |
| `environment_id` | string | Environment ID |
| `agent` | object | Agent configuration |
| `resources` | array | Attached files, repos, and memory stores |
| `metadata` | object | User-provided key-value pairs (max 8 keys) |
| `usage` | object | Cumulative usage: token counts, `server_tool_use` (web search/fetch request counts), `list_cost` (consumption priced at public list rates, as `{amount, currency}` with the amount an integer string in minor units - cents), and `active_seconds` (time with >=1 thread running; concurrent-thread overlap counted once - unlike `stats.active_seconds`, which sums per-thread time) |
| `budget` | object | The session's spend cap, when one was set at creation - see § Session budgets |
| `stats` | object | Timing statistics - `stats.active_seconds` sums per-thread time, unlike `usage.active_seconds` |

### Creating a session

**A session is meaningless without an agent.** Sessions reference a pre-created agent by ID. Create the agent first via `agents.create()`, then reference it:

```ts
// 1. Create the agent (reusable, versioned)
const agent = await client.beta.agents.create(
  {
    name: "Coding Assistant",
    model: "claude-opus-5-6",
    system: "You are a helpful coding agent.",
    tools: [
      {
        type: "agent_toolset_20260401",
        default_config: { permission_policy: { type: "auto" } },
        configs: [
          { name: "web_fetch", enabled: false },
          { name: "web_search", enabled: false },
        ],
      },
    ],
  },
);

// 2. Start a session that references it
const session = await client.beta.sessions.create(
  {
    agent: agent.id,  // string shorthand -> latest version. Or: { type: "agent", id: agent.id, version: agent.version }
    environment_id: environmentId,
    async_tools: { type: "enabled" },
    title: "Hello World Session",
  },
);
```

> Tip: **Watch it live in Console.** While developing, print a link so you can click through to the session UI instead of parsing the event stream: `https://platform.claude.com/workspaces/{workspace}/agents/sessions/{session.id}`. Use `default` for `{workspace}` only when the API key belongs to the org's Default workspace; otherwise substitute the workspace's ID (the session response does not carry it - read it from the Console URL bar or make it a config value). Include this `print`/`console.log` in code you generate for users who are iterating locally.

**Session creation parameters:**

| Field           | Type     | Required | Description                                    |
| --------------- | -------- | -------- | ---------------------------------------------- |
| `agent`         | string or object | **Yes** | Three forms: string shorthand `"agent_abc123"` (latest version); pinned `{type: "agent", id, version}`; or `{type: "agent_with_overrides", id, version?, ...}` to override `model`/`system`/`tools`/`mcp_servers`/`skills` for this session only - see § Override agent configuration for a session |
| `environment_id`| string   | **Yes**  | Environment ID                                 |
| `title`         | string   | No       | Human-readable name (appears in logs/dashboards) |
| `resources`     | array    | No       | Files, GitHub repos, or memory stores, attached to the container at startup. Memory stores are session-create-only (not addable via `resources.add()`). |
| `initial_events`| array    | No       | Events to send at creation, processed in order - collapses create + first send into one call. See § Seeding a session with `initial_events` below. |
| `vault_ids`     | array    | No       | Vault IDs (`vlt_*`) - MCP credentials with auto-refresh + `environment_variable` secrets substituted at egress. See `shared/managed-agents-tools.md` -> Vaults. |
| `budget`        | object   | No       | Hard dollar cap on the session's spend: `{type: "limit", max_list_cost: {amount, currency}}`. **Create-only** - can be changed or removed later, never added. See § Session budgets. |
| `async_tools`   | object   | No       | `{type: "enabled"}` lets the agent keep working and read messages while its tool calls run. **Create-only**, off when omitted (set it on new sessions), and changes how the client answers calls: read `shared/managed-agents-async-tools.md` first. |
| `metadata`      | object   | No       | User-provided key-value pairs                  |

#### Seeding a session with `initial_events`

Creating a session without `initial_events` registers the session in `idle` and starts no work; the sandbox is provisioned when the session first needs it. Passing a **non-empty** `initial_events` array starts the agent loop in the same call - the session is **created directly in `running`**, never passing through `idle`. A client that waits for an `idle -> running` transition to know work began will wait forever; check `status` on the create response instead.

```python
session = client.beta.sessions.create(
    agent=AGENT_ID,
    environment_id=ENVIRONMENT_ID,
    initial_events=[
        {"type": "user.message", "content": [{"type": "text", "text": "Review the auth module."}]},
    ],
)
```

- **Only `user.message` and `user.define_outcome` are accepted**, max **50** events. The tool-result kinds (`user.tool_confirmation`, `user.tool_result`, `user.custom_tool_result`) are rejected because no agent turn exists yet, and `user.interrupt` because there is no turn to stop. Unlike a scheduled deployment's `initial_events`, a session's does **not** accept `system.message`.
- Each event is validated and persisted before the create response returns, in list order, with a server-assigned ID - exactly as if you had posted it to the send-events endpoint immediately after creation. Per-event content rules are the same as on that endpoint.
- **The events are not echoed on the create response.** Read them back with `sessions.events.list(session.id)` if you need their server-assigned IDs.
- **Validation is all-or-nothing:** if any event fails, the whole request is rejected and no session is created. An empty list is equivalent to omitting the field.
- Rejections: more than one `user.define_outcome` -> 400; a `user.define_outcome` without a `rubric` -> 400; more than 100 file-sourced `document` content blocks across the whole list -> 400; a request body over 32 MB -> 413.

An outcome-driven session is therefore a single call - pass one `user.define_outcome` in `initial_events` instead of creating the session and then sending the event (see `shared/managed-agents-outcomes.md`).

**Agent configuration fields** (passed to `agents.create()`):

| Field         | Type     | Required | Description                                    |
| ------------- | -------- | -------- | ---------------------------------------------- |
| `name`        | string   | **Yes**  | Human-readable name (1-256 chars)              |
| `model`       | string or object | **Yes** | Claude model ID (bare string, or an object taking `id`, `speed`, `effort`, and `inference_geo`). See § Effort on the agent model and § Pinning inference geography below. |
| `system`      | string   | No       | System prompt - defines the agent's behavior (up to 100K chars) |
| `tools`       | array    | No       | Encompasses three kinds: (1) pre-built Claude Agent tools (`agent_toolset_20260401`), (2) MCP tools (`mcp_toolset`), and (3) custom client-side tools. Max 256. |
| `mcp_servers` | array    | No       | MCP server connections - standardized third-party capabilities (e.g. GitHub, Asana). Max 20, unique names. See `shared/managed-agents-tools.md` -> MCP Servers. |
| `skills`      | array    | No       | Customized "best-practices" context with progressive disclosure. Max 500. See `shared/managed-agents-tools.md` -> Skills. |
| `description` | string   | No       | Description of the agent (up to 2048 chars)    |
| `multiagent`  | object   | No       | `{type: "multiagent_20261001", subagents: {type: "enabled", predefined_agents: [...]}, workflows: {type: "enabled"}}` - roster this agent may delegate to, and dynamic workflows (on unless disabled; add the system-prompt line for runs). See `shared/managed-agents-multiagent.md`. |
| `metadata`    | object   | No       | Arbitrary key-value pairs (max 16, keys <=64 chars, values <=512 chars) |

### Session budgets

A **session budget** is an optional hard spend ceiling set at session creation. The platform continuously prices everything the session consumes at **public list rates** (the session's **list cost**) and stops issuing new model requests once that total reaches the cap. A session at its budget **pauses and goes `idle` with `stop_reason: budget_reached`** - it is not terminated; history and sandbox are preserved, and changing or removing the budget resumes the paused work automatically.

```python
session = client.beta.sessions.create(
    agent=AGENT_ID,
    environment_id=ENVIRONMENT_ID,
    budget={
        "type": "limit",
        "max_list_cost": {"amount": "2500", "currency": "USD"},  # minor units: "2500" = $25.00
    },
)
```

- `type` is always `"limit"`. `max_list_cost.amount` is the amount in **minor units of the currency (cents), as an integer string** with no leading zeros, > 0 - `"2500"` is $25.00, `"50"` is fifty cents. A string rather than a number so no float rounding is ever applied; decimal forms such as `"25.00"` are rejected. `max_list_cost.currency` is uppercase ISO-4217; **`USD` is the only supported currency.**
- **What counts toward list cost:** model tokens at each served model's list price, web searches at $10 per 1,000, and session running time at $0.08/hour. List cost is *not* your contracted price - with negotiated discounts, the session hits the cap when the list-price total does, and billed spend may be lower.
- **Enforcement is a pre-request gate:** before every model request the platform checks whether consumed list cost has reached the cap and pauses the thread if it has; the request that crosses the cap completes, so the final figure can exceed the cap by at most one model request per running thread. Treat the budget as a bound on new work, not an exact stop.
- The reported `list_cost` is **rounded to the nearest cent** while enforcement compares exact amounts - rounding can move the reported figure up to half a cent in either direction from the exact amount, so a session whose reported `list_cost` equals its cap may not yet be paused. Treat `stop_reason: budget_reached` (or the 400 on `user.message`), not the reported figure, as the signal that the cap was reached.
- **Create-only.** Adding a budget to a session created without one is a 400. Updates accept exactly two changes: **change the cap** (the new value can be higher or lower than the old cap, but must be strictly greater than the consumed list cost, else 400: `budget.max_list_cost must be greater than the session's consumed list cost`) or **remove** (`budget: null` - the `session.updated` event carries `budget: null` rather than a separate flag). Because the consumed cost usually sits a fraction past the old cap when the session pauses, base the new value on the session's reported `usage.list_cost`, not the old `max_list_cost`. **Removal is one-way**: a removed budget can never be re-added; to keep a cap, change it instead.
- **At the cap, only settle events are accepted** - events that resolve work already in progress rather than starting new work: `user.tool_confirmation`, `user.tool_result`, `user.custom_tool_result`, `user.interrupt`. A `user.interrupt` sent while the session is paused at its budget (all threads paused at the cap) is accepted and ignored: it does not appear in the event list and changes nothing. Raise or remove the budget to continue. Anything that starts new work (e.g. `user.message`) is a 400 naming that list. No event resumes the session - only a budget change/removal does.
- With async tools (`shared/managed-agents-async-tools.md`), scripts and calls still open at the cap can continue, so the cost can go further past it.
- **Multiagent:** one budget shared across all threads, no per-thread caps. Threads pause independently; each thread's consumption is priced at its own served model. A pending tool ask outranks the cap: a session with one thread at `requires_action` and another at `budget_reached` reports `requires_action` at the session level - answer it as usual (settle events aren't blocked).
- **Models without a list price can't be budgeted:** a budgeted create whose agent (or any roster agent, including the advisor's model) uses an unpriced model is a 400. If a running budgeted session's usage comes to include one, changing the budget is rejected - remove the budget to resume.
- Stream behavior at the cap and the `session.usage` event: `shared/managed-agents-events.md` § Reaching a session budget.
- Scheduled deployments can carry a budget too - copied onto each fired session, with different update semantics (clearable and re-addable): `shared/managed-agents-scheduled-deployments.md` § Deployment budgets.

> **Not the same thing as Messages-API task budgets.** Session budgets are hard, dollar-denominated, platform-enforced caps on one session. `task_budget` on the Messages API is an advisory, token-denominated budget the model uses to pace itself within one agentic loop.

---

## Agents

**This is where every Managed Agents flow begins.** The agent object is a persisted, versioned configuration - you create it once, then reference it by ID every time you start a session. No agent -> no session.

### Agent Object

The API is **flat** - `model`, `system`, `tools` etc. are top-level fields, not wrapped in an `agent:{}` sub-object.

| Field              | Type     | Required | Description                                        |
| ------------------ | -------- | -------- | -------------------------------------------------- |
| `name`             | string   | Yes      | Human-readable name                                |
| `model`            | string or object | Yes | Claude model ID - bare string, or `{id, speed?, effort?, inference_geo?}` |
| `system`           | string   | No       | System prompt                                      |
| `tools`            | array    | No       | Agent toolset / MCP toolset / custom tools         |
| `mcp_servers`      | array    | No       | MCP server connections                             |
| `skills`           | array    | No       | Skill references (max 500)                         |
| `description`      | string   | No       | Description of the agent                           |
| `multiagent`       | object   | No       | Subagents, dynamic workflows, advisor - see `shared/managed-agents-multiagent.md` |
| `metadata`         | object   | No       | Arbitrary key-value pairs                          |

### Lifecycle: create once, run many, update in place

The agent is a **persistent resource**, not a per-run parameter. The intended pattern:

```
+- setup (once) ---------+     +- runtime (every invocation) -+
| agents.create()        |     | sessions.create(             |
|   -> store agent_id    | ---> |   agent={type:..., id: ID}   |
|     in config/env/db   |     | )                            |
+------------------------+     +------------------------------+
```

**Anti-pattern:** calling `agents.create()` at the top of every script run. This accumulates orphaned agent objects, pays create latency on every invocation, and defeats the versioning model. If you see `agents.create()` in a function that's called per-request or per-cron-tick, that's wrong - hoist it to one-time setup and persist the ID.

> **Recommended - define agents and environments as files and sync them with `ant apply`.** The split is **CLI for the control plane, SDK for the data plane**: agents and environments are relatively static resources you manage with `ant` (version-controlled files, synced by hand or from CI); sessions are dynamic and driven by your application through the SDK. See `shared/anthropic-cli.md` -> *Version-controlled Managed Agents resources* for the file layout, `claude-lock.json`, and the CI flow. The SDK `agents.create()` call shown elsewhere in this doc is the in-code equivalent - use it when you need to provision programmatically, but prefer files + `ant apply` for anything a human maintains.

### Effort on the agent model

Pass `model` as an object to set the effort level: `{"id": "claude-opus-5-6", "effort": "high"}`. `effort` accepts a level string (`low`, `medium`, `high`, `xhigh`, `max`) or an object such as `{"type": "high"}`. The create/update response echoes it in object form and fills in omitted `model` fields with their defaults.

> Warning: **A per-session `model` override replaces the agent's `model` object in full, so the agent's own `effort` isn't carried over.** To run the session at a specific effort level, set `effort` inside the override's `model` object. A level the model doesn't support returns a 400 error, and a `model` override without `effort` runs at that model's default effort level.

The same object form carries `speed` for fast mode, on a model that has it: `{"id": "claude-opus-5-5", "speed": "fast"}`.

### Pinning inference geography (`inference_geo`)

The `model` object also takes `inference_geo` to pin the geography that serves the agent's model requests: `{"id": "claude-opus-5-6", "inference_geo": "us"}`. Accepts `"us"` or `"global"` - and unlike the Messages API, where `inference_geo` is a top-level request parameter, here it is always nested inside `model`, never top-level. When unset, each model request follows the workspace's default inference geo at the time it's served.

- **Validated at every stage:** the pin is checked against the workspace's `allowed_inference_geos` when the agent is saved, when a session is created from it, and on every turn the session serves. If the workspace allowlist later narrows so the pin is no longer allowed, new sessions can't be created from the agent and **running sessions refuse further turns** - pins are never grandfathered (workspaces rely on them for compliance).
- Setting `inference_geo` on a model that doesn't support geographic inference pinning returns a 400.
- **Fixed for a session's lifetime** - the pin can't change mid-session. Set it on the agent, or set/clear it for one session with a `model` override at session create (see § Override agent configuration for a session).
- **Multiagent rosters must be geo-uniform:** the coordinator's pin and every roster member's must all be the same value or all be unset - see `shared/managed-agents-multiagent.md`.
- Like `effort`, an `inference_geo` inside a per-session `model` override **is applied** - and because overrides replace the `model` object in full, an override that *omits* `inference_geo` clears the agent's pin for that session.

### Versioning

Each `POST /v1/agents/{id}` (update) that changes the agent creates a new immutable version - a sequential integer, starting at 1 and incrementing on each such update; an update that changes nothing returns the current version. The agent's history is append-only - you can't edit a past version.

**`version` on update is optional.** Supply it for optimistic concurrency, or omit it to apply the update unconditionally:

| `version` | Behavior | Fits |
|---|---|---|
| Supplied (must be >= 1) | 409 if it doesn't match the agent's current version - **even when the fields you send already equal the stored values**. Re-read and retry. | Interactive callers; the recommended default |
| Omitted | Applies unconditionally. The most recent update silently replaces any concurrent one, with no error to either caller. | Hand-rolled sync loops - e.g. a CI script pushing checked-in agent definitions with `agents.update()`, where the loop owns the agent |

**Update semantics.** Omitted fields are preserved. Scalar fields (`model`, `system`, `name`, `description`) are replaced; `system` and `description` can be cleared with `null`, while `model` and `name` cannot. Array fields (`tools`, `mcp_servers`, `skills`) are replaced wholesale - `null` or `[]` clears them. **`effort` is the sole exception inside a `model` object you supply:** if the model `id` is unchanged, omitting `effort` leaves the stored level alone; if you change the `id`, an omitted `effort` resets to the new model's default. Other `model` fields are replaced along with the object - **supplying `model` without `inference_geo` clears the agent's inference geo pin.**

**Why version:**
- **Reproducibility** - pin a session to a known-good config: `{type: "agent", id, version: 3}`
- **Safe iteration** - update the agent without breaking sessions already running on the old version
- **Rollback** - if a new system prompt regresses, pin new sessions back to the prior version while you debug

**`version` is optional.** Omit it (or use the string shorthand `agent="agent_abc123"`) to get the latest version at session-creation time. Pass it explicitly (`{type: "agent", id, version: N}`) to pin for reproducibility.

**Getting the version to pin:** `agents.create()` and `agents.update()` both return `version` in the response. Store it alongside `agent_id`. To fetch the current latest for an existing agent: `GET /v1/agents/{id}` -> `.version`.

**When to update vs create new:** Update (`POST /v1/agents/{id}`) when it's conceptually the same agent with tweaked behavior (better prompt, extra tool). Create a new agent when it's a different persona/purpose. Rule of thumb: if you'd give it the same `name`, update.

### Agent Endpoints

| Operation        | Method   | Path                                  |
| ---------------- | -------- | ------------------------------------- |
| Create           | `POST`   | `/v1/agents`                          |
| List             | `GET`    | `/v1/agents`                          |
| Get              | `GET`    | `/v1/agents/{id}`                     |
| Update           | `POST`   | `/v1/agents/{id}`                     |
| Archive          | `POST`   | `/v1/agents/{id}/archive`             |

> Warning: **Archive is permanent.** Archiving makes the agent read-only: existing sessions continue to run, but **new sessions cannot reference it**, and there is no unarchive. Since agents have no `delete`, this is the terminal lifecycle state. Never archive a production agent as routine cleanup.

### Using an Agent in a Session

Reference the agent by string ID (latest version) or by object with an explicit version:

```python
# String shorthand - uses the agent's latest version
session = client.beta.sessions.create(
    agent=agent.id,
    environment_id=environment_id,
)

# Or pin to a specific version (int)
session = client.beta.sessions.create(
    agent={"type": "agent", "id": agent.id, "version": agent.version},
    environment_id=environment_id,
)
```

### Override agent configuration for a session

The third `agent` form, `agent_with_overrides`, replaces parts of the agent's configuration for **a single session** - try a different model or grant an extra tool without versioning the agent. Pass `id` (and optionally `version`; omitted = latest, same default as the other two forms) plus any of `model`, `system`, `tools`, `mcp_servers`, `skills`:

```python
session = client.beta.sessions.create(
    agent={
        "type": "agent_with_overrides",
        "id": agent.id,
        "model": "claude-opus-5-6",   # replace the agent's model for this session
        "system": None,           # clear the system prompt for this session
    },
    environment_id=environment_id,
)
```

Each overridable field follows tri-state rules:
- **Omit** -> the session inherits the value from the referenced agent version.
- **`null` (or `[]` for list fields)** -> the session runs with that field cleared. Applies in full to `system` and `skills`. Three exceptions: `model` is never clearable (`model: null` -> 400 `agent_model_required`); clearing `tools` returns 400 when the session's effective `skills` is non-empty (skills require the `read` tool); and clearing `mcp_servers` returns 400 when the effective `tools` still contains an `mcp_toolset` referencing one of the agent's servers - override `tools` in the same request to drop those entries, then clear `mcp_servers`.
- **A value** -> replaces the agent's value **in full**. Overrides never merge - a `tools` override must list every tool the session should have. A `model` override also replaces the agent's `model` object in full: the agent's own `effort` isn't carried over, so set `effort` inside the override's `model` object to run the session at a specific effort level (a level the model doesn't support returns a 400 error, and a `model` override without `effort` runs at that model's default effort level). An `inference_geo` inside a `model` override **is** applied - and because the object is replaced in full, an override that omits it clears the agent's pin, so the session follows the workspace's default inference geo. The overridden value is validated against the workspace's `allowed_inference_geos` at session create.

Overrides are session-local: they do **not** modify the agent resource or create a new agent version. The response's `agent` object reflects the post-override configuration, while its `id` and `version` still identify the base agent - so you can trace a session back to its base. In multiagent sessions, overrides apply to the coordinator and its `{type: "self"}` copies; roster agents referenced by ID always use their own as-created configuration (see `shared/managed-agents-multiagent.md`).

### Updating the agent configuration mid-session

`sessions.update()` can change `agent.tools` and `agent.mcp_servers` (including permission policies and the per-tool web settings - `allowed_domains` / `blocked_domains` etc., see `shared/managed-agents-tools.md` § Web search & web fetch settings) on an **existing** session. Updated domain lists apply to the rest of the session. This is a **session-local override** - it does not create a new agent version and does not propagate back to the agent object. The provided arrays are **full replacements** (keep the toolset's `default_config` and `configs`, and each custom tool's `permission_policy`, or the policy reverts to `always_allow` and the web tools come back on); to append one tool, `GET` the session, modify, and `POST` back. The session must be `idle` - interrupt first if running. (With async tools, `running` can mean that the agent only waits for a call, and an interrupt ends that work: `shared/managed-agents-async-tools.md`.) `vault_ids` is **create-only**: the update param exists in the SDK but is rejected by the API ("Not yet supported") - attach vaults when you create the session.

Among the agent-configuration fields, only `tools` and `mcp_servers` can change after a session is created - to run with a `model`, `system`, or `skills` other than the agent's values, use `agent_with_overrides` at create time (above). (`title`, `metadata`, and `budget` have their own session-update paths - see § Session operations / § Session budgets.) The agent's model configuration - including its `inference_geo` pin - and its configured `system` field are fixed for the session's lifetime; you can still **append system-level context between turns** by sending a `system.message` event (see `shared/managed-agents-events.md` § Adding system context mid-session).

```python
client.beta.sessions.update(
    session.id,
    agent={
        "tools": [
            {
                "type": "agent_toolset_20260401",
                "default_config": {"permission_policy": {"type": "auto"}},
                "configs": [
                    {"name": "web_fetch", "enabled": False},
                    {"name": "web_search", "enabled": False},
                ],
            },
            {"type": "mcp_toolset", "mcp_server_name": "linear"},
        ],
        "mcp_servers": [{"type": "url", "name": "linear", "url": "https://mcp.linear.app/sse"}],
    },
)
```

