# Managed Agents - Environments & Resources

## Environments

Creating a session requires an `environment_id`. Environments are **reusable configuration templates** for spinning up containers in Anthropic's infrastructure - you might create different environments for different use cases (e.g. data visualization vs web development, with different package sets). Anthropic handles scaling, container lifecycle, and work orchestration.

### Networking

| Network Policy   | Description                                                   |
| ---------------- | ------------------------------------------------------------- |
| `unrestricted`   | Full egress (except for a general safety blocklist)           |
| `limited`        | Deny-by-default; opt in via `allowed_hosts` / `allow_package_managers` / `allow_mcp_servers` |

```json
{
  "networking": {
    "type": "limited",
    "allow_package_managers": true,
    "allow_mcp_servers": true,
    "allowed_hosts": ["api.example.com"]
  }
}
```

All three `limited` fields are optional. `allow_package_managers` (default `false`) permits PyPI/npm/etc.; `allow_mcp_servers` (default `false`) permits the agent's configured MCP server endpoints without listing them in `allowed_hosts`. In `allowed_hosts`, a bare hostname matches that exact host: `example.com` does not match `www.example.com`. `*.example.com` matches every subdomain of `example.com`, but not `example.com` itself.

**MCP caveat:** Under `limited` networking, either set `allow_mcp_servers: true` or add each MCP server domain to `allowed_hosts`. Otherwise creating a session for an agent that declares those servers fails with a 400 naming the blocked hosts.

**Packages caveat:** Under `limited` networking, `packages` requires `allow_package_managers: true`; otherwise the request fails with a 400. Listing the registry in `allowed_hosts` is not enough.

**With `limited` networking, `allowed_hosts` also applies to `web_search` / `web_fetch`**, which run on Anthropic's servers. A `web_fetch` call for a URL on a host that `allowed_hosts` does not match returns an error result to the agent, and `web_search` omits results from hosts that it does not match; `allow_package_managers` and `allow_mcp_servers` add no hosts for these tools. When `allowed_hosts` lists no hosts, no `web_fetch` or `web_search` call returns a page or a search result. A host that you add to `allowed_hosts` for these tools is also open to the sandbox. `unrestricted` networking and self-hosted environments do not limit these tools. Turn them off (`enabled: false`) unless the job needs the web; when it does, list the sites in `allowed_hosts` and also in the tool's `allowed_domains` (or set `blocked_domains` to shut some out). `enabled` and the two domain lists go on the tool's `configs` entry in the agent toolset - see `shared/managed-agents-tools.md` § Agent Toolset and § Web search & web fetch settings.

### Creating an environment

The SDK adds `managed-agents-2026-04-01` automatically. TypeScript:

```ts
const env = await client.beta.environments.create({
  name: "my_env",
  config: {
    type: "cloud",
    networking: { type: "limited", allow_package_managers: true, allow_mcp_servers: true },
  },
});
```

### Self-hosted sandboxes

To run tool execution in **your own infrastructure** instead of Anthropic's, set `config: {type: "self_hosted"}` - the agent loop stays on Anthropic's side, but `bash` / file ops / code execute in a container you control via an outbound-polling worker. The `networking` block does not apply (you control egress). Resource mounting (`file`, `github_repository`) and memory stores behave differently - see `shared/managed-agents-self-hosted-sandboxes.md` for the worker, credentials, and cloud-vs-self-hosted comparison.

### Environment CRUD

| Operation        | Method   | Path                                       | Notes |
| ---------------- | -------- | ------------------------------------------ | ----- |
| Create           | `POST`   | `/v1/environments`                         | |
| List             | `GET`    | `/v1/environments`                         | Paginated (`limit`, `page`) |
| Get              | `GET`    | `/v1/environments/{id}`                    | |
| Update           | `POST`   | `/v1/environments/{id}`                    | Changes apply only to **new** containers; existing sessions keep their original config |
| Delete           | `DELETE` | `/v1/environments/{id}`                    | Returns 204. |
| Archive          | `POST`   | `/v1/environments/{id}/archive`            | Makes it **read-only**; existing sessions continue, new sessions cannot reference it. No unarchive - terminal state. |

---

## Resources

Attach files, GitHub repositories, and memory stores to a session. Resources are resolved during session creation, so a bad `file_id` or an unreachable repo surfaces on the create call rather than mid-run. Creating a session does **not** by itself start work or provision the sandbox - without `initial_events` the session is only registered, and the sandbox comes up when the session first needs it (see `shared/managed-agents-core.md` -> Seeding a session with `initial_events`). Max **999 file resources** per session. Multiple GitHub repositories per session are supported. For `type: "memory_store"` resources (persistent cross-session memory - max 8 per session), see `shared/managed-agents-memory.md`.

### File Uploads (input - host -> agent)

Upload a file first via the Files API, then reference it by `file_id` (and optionally a `mount_path`):

```ts
// 1. Upload
const file = await client.beta.files.upload({
  file: fs.createReadStream("data.csv"),
});

// 2. Attach as a session resource
const session = await client.beta.sessions.create({
  agent: agent.id,
  environment_id: envId,
  resources: [
    { type: "file", file_id: file.id, mount_path: "/data.csv" }
  ],
});
```

**A file's `mount_path` is rooted under `/mnt/session/uploads/`:** `mount_path: "/data.csv"` puts the file at `/mnt/session/uploads/data.csv`, not at `/data.csv`.

`mount_path` is optional; when set, it should be absolute. Without it, the file lands at `/mnt/session/uploads/<file_id>`. A prompt that points the agent at the file should use the full `/mnt/session/uploads/...` path. Parent directories are created automatically. Agent working directory defaults to `/workspace`. Files are mounted read-only - the agent writes modified versions to new paths.

### Session outputs (output - agent -> host)

The agent can write files to `/mnt/session/outputs/` during a session. These are automatically captured by the Files API and can be listed and downloaded afterwards:

```ts
// After the turn completes, list output files scoped to this session:
for await (const f of client.beta.files.list({
  scope_id: session.id,
  betas: ["managed-agents-2026-04-01"],
})) {
  if (!f.downloadable) continue; // the list also holds the files you mounted
  console.log(f.filename, f.size_bytes);
  const resp = await client.beta.files.download(f.id);
  const text = await resp.text();
}
```

**Requirements:**
- A self-hosted sandbox has no `/mnt/session/outputs/`, and its worker doesn't upload deliverables. There, name an output directory under the working directory in the agent's system prompt (by its full path), and collect the files yourself.
- The `write` tool (or `bash`) must be enabled for the agent to create output files.
- Session-scoped `files.list` / `files.download` captures outputs written to `/mnt/session/outputs/`.
- The filter parameter is **`scope_id`** (REST query param `?scope_id=<session_id>`). Filtering by `scope_id` requires the `managed-agents-2026-04-01` header, which `client.beta.files` does not add, so pass `betas: ["managed-agents-2026-04-01"]` explicitly (on raw HTTP, send `anthropic-beta: managed-agents-2026-04-01`); the list call uses the `beta` files namespace only to pass that header, and upload and download also work on `client.files`. Requires `@anthropic-ai/sdk` >= 0.88.0 / `anthropic` (Python) >= 0.92.0 - older versions don't type `scope_id`. In the `ant` CLI, use `ant beta:files list --scope-id <session_id> --beta managed-agents-2026-04-01`.
- Pass the session ID returned by `sessions.create()` verbatim (e.g. `sesn_011CZx...`) - the API validates the prefix.
- There's a brief indexing lag (~1-3s) between `session.status_idle` and output files appearing in `files.list`. Retry once or twice if empty.

> **Fallback when `scope_id` filtering is unavailable** (older SDK, or endpoint returns an error): send a follow-up `user.message` asking the agent to `read` each file under `/mnt/session/outputs/` and return the contents. The agent streams the file bodies back as `agent.message` text. This works for text files only and costs output tokens - use it to unblock, not as the primary path.

This gives you a bidirectional file bridge: upload reference data in, download agent artifacts out.

### GitHub Repositories

Clones a GitHub repository into the session container during initialization, before the agent begins execution. The agent can read, edit, commit, and push via `bash` (`git`). Multiple repositories per session are supported - add one `resources` entry per repo. Repositories are cached, so future sessions that use the same repository start faster.

Mounting a repository also loads any skills stored in its root `.claude/skills` directory - discovered once per session, from the repository state checked out at session start (cloud sandboxes only). See `shared/managed-agents-tools.md` -> Skills from a GitHub repository.

Repositories are attached for the lifetime of the session - to change which repositories are mounted, create a new session. You **can** rotate a repository's `authorization_token` on a running session via `client.beta.sessions.resources.update(resource_id, {session_id, authorization_token})`; the resource `id` is returned at session creation and by `resources.list()`.

**Fields:**

| Field | Required | Notes |
|---|---|---|
| `type` | Yes | `"github_repository"` |
| `url` | Yes | The GitHub repository URL |
| `authorization_token` | Yes | GitHub Personal Access Token with repository access. **Never echoed in API responses.** |
| `mount_path` | No | Path where the repository will be cloned. Defaults to `/workspace/<repo-name>`. |
| `checkout` | No | `{type: "branch", name: "..."}` or `{type: "commit", sha: "..."}`. Defaults to the repo's default branch. |

**Token permission levels** (fine-grained PATs):
- `Contents: Read` - clone only
- `Contents: Read and write` - push changes and create pull requests

**How auth works:** `authorization_token` is never placed inside the container. `git pull` / `git push` and GitHub REST calls against the attached repository are routed through an Anthropic-side git proxy that injects the token after the request leaves the sandbox. Code running in the container - including anything the agent writes - cannot read or exfiltrate it.

> Important: **To generate pull requests** you also need GitHub **MCP server** access - the `github_repository` resource gives filesystem + git access only. See `shared/managed-agents-tools.md` -> MCP Servers. The PR workflow is: edit files in the mounted repo -> push branch via `bash` (authenticated via the git proxy using `authorization_token`) -> create PR via the MCP `create_pull_request` tool (authenticated via the vault).

**TypeScript:**

```ts
// 1. Create the agent - declare GitHub MCP (no auth here)
const agent = await client.beta.agents.create(
  {
    name: 'GitHub Agent',
    model: 'claude-opus-5-6',
    mcp_servers: [
      { type: 'url', name: 'github', url: 'https://api.githubcopilot.com/mcp/' },
    ],
    tools: [
      {
        type: 'agent_toolset_20260401',
        default_config: { enabled: true, permission_policy: { type: 'auto' } },
        configs: [
          { name: 'web_fetch', enabled: false },
          { name: 'web_search', enabled: false },
        ],
      },
      { type: 'mcp_toolset', mcp_server_name: 'github' },
    ],
  },
);

// 2. Start a session - attach vault for MCP auth + mount the repo
const session = await client.beta.sessions.create({
  agent: agent.id,
  environment_id: envId,
  vault_ids: [vaultId],  // vault contains the GitHub MCP OAuth credential
  resources: [
    {
      type: 'github_repository',
      url: 'https://github.com/owner/repo',
      authorization_token: process.env.GITHUB_TOKEN,  // repo clone token (!= MCP auth)
      checkout: { type: 'branch', name: 'main' },
    },
  ],
});
```

**Python:**

```python
import os

agent = client.beta.agents.create(
    name="GitHub Agent",
    model="claude-opus-5-6",
    mcp_servers=[{
        "type": "url",
        "name": "github",
        "url": "https://api.githubcopilot.com/mcp/",
    }],
    tools=[
        {
            "type": "agent_toolset_20260401",
            "default_config": {"enabled": True, "permission_policy": {"type": "auto"}},
            "configs": [
                {"name": "web_fetch", "enabled": False},
                {"name": "web_search", "enabled": False},
            ],
        },
        {"type": "mcp_toolset", "mcp_server_name": "github"},
    ],
)

session = client.beta.sessions.create(
    agent=agent.id,
    environment_id=env_id,
    vault_ids=[vault_id],  # vault contains the GitHub MCP OAuth credential
    resources=[{
        "type": "github_repository",
        "url": "https://github.com/owner/repo",
        "authorization_token": os.environ["GITHUB_TOKEN"],  # repo clone token (!= MCP auth)
        "checkout": {"type": "branch", "name": "main"},
    }],
)
```

---

## Files API

Upload and manage files for use as session resources, and download files the agent wrote to `/mnt/session/outputs/`.

| Operation        | Method   | Path                                  | SDK |
| ---------------- | -------- | ------------------------------------- | --- |
| Upload           | `POST`   | `/v1/files`                           | `client.beta.files.upload({ file })` |
| List             | `GET`    | `/v1/files?scope_id=...`              | `client.beta.files.list({ scope_id, betas: ["managed-agents-2026-04-01"] })` |
| Get Metadata     | `GET`    | `/v1/files/{id}`                      | `client.beta.files.retrieveMetadata(id)` |
| Download         | `GET`    | `/v1/files/{id}/content`              | `client.beta.files.download(id)` -> `Response` |
| Delete           | `DELETE` | `/v1/files/{id}`                      | `client.beta.files.delete(id)` |

The `scope_id` filter on List scopes the results to files written to `/mnt/session/outputs/` by that session. Without the filter, you get all files uploaded to your account.
