# Managed Agents - Events & Steering

## Events

### Sending Events

Send events to a session via `POST /v1/sessions/{id}/events`.

| Event Type                | When to Send                                        |
| ------------------------- | --------------------------------------------------- |
| `user.message`            | Send a user message |
| `user.interrupt`          | Interrupt the agent while it's running |
| `user.tool_confirmation`  | Approve/deny a tool call that paused for approval (`always_ask`, or `auto` when the server reached no determination) |
| `user.custom_tool_result` | Provide result for a custom tool call |
| `user.define_outcome`     | Start a rubric-graded iterate loop - see `shared/managed-agents-outcomes.md` |
| `system.message`          | Append privileged system-level context for this turn and every turn after it; see § Adding system context mid-session |

#### Adding system context mid-session (`system.message`)

The `system` field on the agent definition sets the top-level system prompt and is fixed for the session's lifetime. A `system.message` event **appends** to the session's system context as a `role: "system"` turn - it does not replace that prompt. The content applies to the accompanying turn and all subsequent turns. Use it for a different persona, revised constraints, or runtime-fetched context that should shape behavior going forward:

```python
client.beta.sessions.events.send(
    session.id,
    events=[
        {
            "type": "system.message",
            "content": [
                {"type": "text", "text": "The user's current timezone is America/New_York."},
            ],
        },
    ],
)
```

Constraints:

- **Model-gated: Claude Fable 5.2, Claude Mythos 5.2, Claude Fable 5.1, Claude Mythos 5.1, Claude Fable 5, Claude Mythos 5, Claude Opus 4.8 and later, Claude Sonnet 5.5 and later, and Claude Haiku 5.5 (not Claude Sonnet 5).** Only the agent's **primary** model is checked - `system.message` lands on the primary thread only, so subagent models are not considered. On an unsupported primary model the event is rejected with a `model_does_not_support_mid_conversation_system` validation error.
- **While the session is idle with `stop_reason: requires_action`** (blocked on `user.custom_tool_result` / `user.tool_confirmation`), a `system.message` is accepted **only when it trails a tool result event in the same request**. Sent on its own - or alongside a `user.message` - it is rejected until the pending tool events are resolved. With async tools (`shared/managed-agents-async-tools.md`), it can also follow a `user.message` in the same request.
- `content` accepts 1-1000 text items.

### Receiving Events

Three methods:

1. **Streaming (SSE)**: `GET /v1/sessions/{id}/events/stream` - real-time Server-Sent Events. **Long-lived** - the server sends periodic heartbeats to keep the connection alive.
2. **Polling**: `GET /v1/sessions/{id}/events` - paginated event list (query params: `limit` default 1000, `page`). **Returns immediately** - this is a plain paginated GET, not a long-poll.
3. **Webhooks**: Anthropic POSTs session state transitions to your HTTPS endpoint - thin payloads (IDs only), HMAC-signed, Console-registered. See `shared/managed-agents-webhooks.md`.

**No-code inspection - the Console session viewer** (Console sidebar -> **Managed Agents** -> **Sessions**; Developers and Admins only). Point users here for debugging before they parse the stream themselves: a session list (ID, name, status, agent, tokens in/out, cost; filter by status/created, search by ID); a **timeline minimap** with one lane per thread in multiagent sessions; the **transcript** grouped by model request (thinking, tool calls with inputs/results, streaming text) with a **Filter events** box (matches ID, type, tool name, or text; Enter steps between matches) and copy/download-as-JSON (filtered export when a filter is active); and an **Inspector** side panel (toggle with `d`) with five tabs - **Session** (details, metadata, cumulative-cost chart vs. budget), **Events** (raw events in server order, JSON per event, plus a **Deltas** view for messages that streamed while the page was open), **Tools** (every configured tool with call counts, failures, median duration; jump to any call), **Resources** (mounted files, repos, memory stores with per-session memory changes, `/mnt/session/outputs` files, skills under `/workspace/skills`), **Threads** (status, context size, cost per thread; context-size chart for the current thread; switch threads). Deep-link with `?event={event_id}` on the session URL - handy to include in error reports alongside the Console link from `shared/managed-agents-core.md`.

All **persisted** events carry `id`, `type`, and `processed_at` (ISO 8601), set when the event finishes processing. On events you send, `processed_at` is `null` while the event is still queued behind earlier ones - **except** `user.define_outcome`, `user.custom_tool_result`, and `user.tool_result`, which are processed on receipt and echoed back with `processed_at` already populated. The stream-only `event_start` / `event_delta` preview events (see § Live previews) carry only the `id` of the event they preview.

> Warning: **Robust polling (raw HTTP).** If you bypass the SDK and roll your own poll loop, don't rely on `requests` or `httpx` timeouts as wall-clock caps - they're **per-chunk** read timeouts, reset every time a byte arrives. A trickling response (heartbeats, a wedged chunked-encoding body, a misbehaving proxy) can keep the call blocked indefinitely even with `timeout=(5, 60)` or `httpx.Timeout(120)`. Neither library has a "total wall-clock" timeout built in. For a hard deadline: track `time.monotonic()` at the loop level and break/cancel if a single request exceeds your budget (e.g. via a watchdog thread, or `asyncio.wait_for()` around async httpx). **Prefer the SDK** - `client.beta.sessions.events.stream()` and `client.beta.sessions.events.list()` handle timeout + retry sanely.
>
> If `GET /v1/sessions/{id}/events` (paginated) ever hangs after headers, you've likely hit `GET /v1/sessions/{id}/events/stream` by mistake or a server-side stall - report it; don't treat it as a client-config problem.

### Event Types (Received)

Event types use dot notation, grouped by namespace:

| Event Type | Description |
| --- | --- |
| `agent.message` | Agent text output |
| `agent.thinking` | Progress signal that the agent is thinking - it does **not** carry the thinking content |
| `agent.tool_use` | Agent used a built-in tool (`agent_toolset_20260401`). Carries `evaluated_permission` (`allow`/`ask`/`deny`) and usually `evaluation` - see `shared/managed-agents-tools.md` § `evaluated_permission` and `evaluation` |
| `agent.tool_result` | Result from a built-in tool |
| `agent.mcp_tool_use` | Agent used an MCP tool. Carries `evaluated_permission` and usually `evaluation`, same as `agent.tool_use` |
| `agent.mcp_tool_result` | Result from an MCP tool |
| `agent.custom_tool_use` | Agent invoked a custom tool. Read its `evaluated_permission` to see whether to run the call and send `user.custom_tool_result` (`shared/managed-agents-tools.md` § Custom Tools) |
| `agent.thread_context_compacted` | Conversation context was compacted |
| `session.status_idle` | Agent has finished the current task, and is awaiting input. It's either waiting for input to continue working via a `user.message`, blocked awaiting a `user.custom_tool_result` or `user.tool_confirmation`, or paused because the session budget cap was reached. The `stop_reason` attached contains more information about why the Agent has stopped working. With async tools, a call can wait on you with no idle (`shared/managed-agents-async-tools.md`). |
| `session.status_running` | Session has starting running, and the Agent is actively doing work. |
| `session.status_rescheduled` | Session is (re)scheduling after a retryable error has occurred, ready to be picked up by the orchestration system. |
| `session.status_terminated` | Session ended and is irreversibly unusable - **on completion or on error**, not error-only. |
| `session.updated` | A session update changed at least one field - carries only the changed fields (a budget removal carries `budget: null`) |
| `session.usage` | Snapshot of the session's cumulative usage and tracked list cost - see § Reaching a session budget below |
| `session.error` | Error occurred during processing |
| `span.model_request_start` | Model inference started |
| `span.model_request_end` | Model inference completed |
| `span.outcome_evaluation_start` / `_ongoing` / `_end` | Grader progress for outcome-oriented sessions - see `shared/managed-agents-outcomes.md` |
| `session.thread_created` | Subagent thread spawned (multiagent), an advisor consultation started (thread name `anthropic.advisor`), or a workflow run created a thread (`workflow_run_id` is the run's id, and `null` on any other thread) - see `shared/managed-agents-multiagent.md` |
| `session.thread_status_running` / `_idle` / `_rescheduled` / `_terminated` | Thread status transitions - mostly seen in multiagent sessions, but a single-agent session's primary thread also emits `_idle` when pausing at a session budget (§ Reaching a session budget). `_idle` carries `stop_reason`. |
| `agent.thread_message_sent` / `_received` | Cross-thread message, carries `to_session_thread_id` / `from_session_thread_id` (multiagent) |
| `workflow_run.created` / `.status_running` / `.status_idle` / `.status_ended` / `.phase_started` / `.phase_ended` / `.error` | A workflow run was created, is running or idle, or ended (with `result`), or one of its phases started or ended, or the server reports an error of a run or a start it refused - see `shared/managed-agents-multiagent.md` § Dynamic workflows |

The stream also echoes back user-sent events (`user.message`, `user.interrupt`, `user.tool_confirmation`, `user.tool_result`, `user.custom_tool_result`, `user.define_outcome`) - except a `user.interrupt` sent while the session is paused at its budget, which is accepted and ignored and never appears (§ Reaching a session budget), and a `user.tool_confirmation` for a call that closed first.

Stream-only delta preview events (`event_start`, `event_delta`) are the one exception to the `{domain}.{action}` naming convention - see § Live previews below; they never appear in `GET /v1/sessions/{id}/events`.

---

## Live previews

By default, assistant text reaches the stream as buffered `agent.message` events - emitted only after the model request that produced them finishes. **Live previews** let you render that text incrementally while the model is still generating. The buffered `agent.message` is always the authoritative record; a client that ignores previews still receives a complete, correct stream. The wire format is **not** Messages-API streaming: the delta type is `content_delta`, not `content_block_delta`, so Messages-API accumulator code does not carry over unchanged.

**Opt in per stream connection** by adding the `event_deltas[]` query parameter, repeated once per event type to preview. Accepted values: `agent.message`, `agent.thinking` - any other value returns a 400, as does a request with more than 100 values. **Both stream endpoints accept it:** the session-level stream (`GET /v1/sessions/{id}/events/stream`) and each session thread's own stream (`GET /v1/sessions/{sid}/threads/{tid}/stream`). In a shell, quote the URL or percent-encode the brackets as `%5B%5D` - bare `[]` is a glob pattern.

**Previews are thread-scoped.** A connection previews only the thread it is reading. A child thread's previews are delivered on that child's stream and are *never* cross-posted to the session-level stream, whose previews stay scoped to the primary thread. To watch a subagent's text as the model generates it, open that subagent's thread stream - see `shared/managed-agents-multiagent.md`. Run one accumulator instance per connection.

```python
stream = client.beta.sessions.events.stream(
    session_id=session.id,
    event_deltas=["agent.message"],
)
```

When a previewed event begins, the stream emits an `event_start` carrying the upcoming event's `type` and `id`; for `agent.message` it's followed by `event_delta` events carrying incremental text:

```json
{"type": "event_start", "event": {"type": "agent.message", "id": "sevt_01abc..."}}
{"type": "event_delta", "event_id": "sevt_01abc...", "delta": {"type": "content_delta", "index": 0, "content": {"type": "text", "text": "Here is the summary"}}}
```

`event_start` and `event_delta` have no `id` or `processed_at` of their own - the only identifier they carry is the `id` of the event they preview. For `agent.thinking`, **only** the `event_start` is emitted (a "thinking has started" signal) - no deltas follow, and the buffered `agent.thinking` that concludes the preview carries no thinking content either. It is a progress signal, not a content carrier; there is nothing to read out of it.

**Accumulate-and-reconcile pattern.** Treat the preview as a scratch buffer keyed by `(event_id, index)`. On `event_start`, create an empty entry for the announced `id`. On each `event_delta`, append `delta.content.text` to `(event_id, delta.index)` and render the running text. When the buffered `agent.message` arrives, match it by `id`, **discard the accumulated preview**, and render the message's content instead. The identifiers always line up: `event_start.event.id`, every `event_delta.event_id`, and the buffered event's `id` are the same value. On a normal turn the order is fixed: `session.status_running` -> `span.model_request_start` -> `event_start` -> `event_delta`* -> buffered `agent.message` -> `span.model_request_end`. If the turn errors or is interrupted the buffered event may never arrive, but `span.model_request_end` still does - close any unreconciled preview when you see it. Python/TypeScript/Go SDKs ship an accumulator helper that implements this; in other SDKs apply the manual pattern to the generated event types.

**Two guarantees the pattern relies on:** concatenating a preview's deltas in arrival order, keyed by `(event_id, index)`, yields a *prefix* of `content[index].text` in the buffered event (a prefix, not necessarily the whole text - deltas may be shed under load); and a connection emits at most one `event_start` per `event_id`, with the buffered event as the last thing that connection delivers for that `id`.

**Limitations:**
- **Best effort** - under load the server may shed deltas for an event; you receive a contiguous prefix and then no further deltas for that event. The buffered `agent.message` still arrives complete. Never treat an accumulated preview as final.
- **No replay on reconnect** - deltas are delivered only to the connection that opted in, while it's open; this holds for the session-level stream and each thread stream alike. A connection opened after a model request started receives no deltas for that in-flight event. After a drop, follow the consolidation pattern in § Reconnecting after a dropped stream - the history fetch returns any buffered events emitted during the gap; missed deltas cannot be re-requested.
- **One thread, text only** - previews cover assistant text on the thread the connection is reading. Tool use, tool results, MCP results, and activity on any *other* thread are never previewed on that connection.
- **Never persisted** - `event_start` / `event_delta` exist only on the live SSE stream, never in `GET /v1/sessions/{id}/events` or any thread's event history.

**Troubleshooting:**

| You see | What it means |
| --- | --- |
| Buffered events but no `event_start` / `event_delta` | This connection didn't opt in (`event_deltas[]` is per connection, not per session), or the turn ran on a different thread. List `GET /v1/sessions/{sid}/threads` to find which one ran. |
| 404 on the stream URL | Wrong path or ID, or the request carries no managed-agents beta header - the thread endpoints are beta-gated, so without it they don't exist. The thread path is `/threads/{tid}/stream`, **not** `/threads/{tid}/events/stream` (which doesn't exist) and not `/events/stream` (session level only). |
| 400 naming `event_deltas` | Only `agent.message` and `agent.thinking` are accepted, max 100 values. |

---

## Steering Patterns

Practical patterns for driving a session via the events surface.

### Stream-first ordering

**Open the stream before sending events.** The stream only delivers events that occur *after* it's opened - it does not replay current state or historical events. If you send a message first and open the stream second, events emitted before it opens (including fast status transitions) never arrive on that stream; list the session's events to read them.

```ts
// Correct - open the stream, then send
const stream = await openStream(sessionId);  // opens SSE connection
await sendMessage(sessionId, text);

// Wrong - events emitted before the stream opens never arrive on it
await sendMessage(sessionId, text);
const stream = await openStream(sessionId);
```

**For full history,** use `GET /v1/sessions/{id}/events` (paginated list) - the stream only gives you live events from connection onward.

### Reconnecting after a dropped stream

**The SSE stream has no replay.** If your connection drops (httpx read timeout, network blip) and you reconnect, you only get events emitted *after* reconnection. Any events emitted during the gap are lost from the stream.

**The consolidation pattern:** on every (re)connect, overlap the stream with a history fetch and dedupe by event ID:

```python
def connect_with_consolidation(client, session_id):
    # 1. Open the SSE stream first
    stream = client.beta.sessions.events.stream(session_id=session_id)

    # 2. Fetch history to cover any gap
    history = client.beta.sessions.events.list(
        session_id=session_id,
    )

    # 3. Yield history first, then stream - dedupe by event.id
    seen = set()
    for ev in history:
        if not ev.processed_at:
            continue  # still queued: the stream sends it once it's processed
        seen.add(ev.id)
        yield ev
    for ev in stream:
        if ev.id not in seen:
            seen.add(ev.id)
            yield ev
```

Don't start a call from the history that has a result or that your own record shows you started, and answer the rest; with async tools, see `shared/managed-agents-async-tools.md` -> Reconnecting.

### Message queuing

**You don't have to wait for a response before sending the next message.** User events are queued server-side and processed in order. This is useful for chat bridges where the user sends rapid follow-ups:

```ts
const stream = await openStream(sessionId);
// All three go into one session; agent processes them in order
await sendMessage(sessionId, "Summarize the README");
await sendMessage(sessionId, "Actually also check the CONTRIBUTING guide");
await sendMessage(sessionId, "And compare the two");
// Read that stream - agent responds to all three as a coherent turn
```

Events can be sent up to the Session at any time. There is no need to wait on a specific session status to enqueue new events via `client.beta.sessions.events.send()`. Two exceptions: while a call is waiting on you (`stop_reason: requires_action`) or the session is paused at its budget (`budget_reached`), only settle events are accepted - a `user.message` there is a 400 (with async tools, a session waiting on you usually accepts it: `shared/managed-agents-async-tools.md`). See § Reaching a session budget.

### Interrupt

A `user.interrupt` event **jumps the queue** (ahead of any pending user messages) and forces the session into `idle`. Exception: while the session is paused at its budget, an interrupt is accepted and ignored - it is never persisted and changes nothing (§ Reaching a session budget). Use this for "stop" / "nevermind" / "cancel" commands:

```ts
await client.beta.sessions.events.send(sessionId, {
  events: [{ type: 'user.interrupt' }],
});
```

The agent stops mid-task. It does not see the interrupt as a message - it just halts. Send a follow-up `user` event to explain what to do instead. If an outcome is active, the interrupt also marks `span.outcome_evaluation_end.result: "interrupted"` (see `shared/managed-agents-outcomes.md`) - though not at a budget pause, where the interrupt is accepted and ignored (see § Reaching a session budget).

**The interrupted turn ends with `stop_reason: end_turn`** - the same value a turn that finishes on its own carries. There is no interruption-specific stop reason, so a drain loop can't distinguish the two from `stop_reason` alone; track that you sent the interrupt.

**Against an already-`idle` session an interrupt is normally a no-op.** The exception is a session on a self-hosted environment whose worker failed the claimed work item (a memory-store mount error, for instance): it sits `idle` with `stop_reason: requires_action` and no error event, and `user.interrupt` re-queues the work for the next worker claim (`shared/managed-agents-self-hosted-sandboxes.md` § Memory stores -> Troubleshooting).

**In a multiagent session, omitting `session_thread_id` interrupts every non-archived thread, including the primary** - it is not primary-only; with dynamic workflows, `shared/managed-agents-multiagent.md` § Dynamic workflows -> Interrupting with runs open says what it does to runs. Pass `session_thread_id` to stop one thread. See `shared/managed-agents-multiagent.md`.

> **Note**: Interrupt events may have empty IDs in the current implementation. When troubleshooting, use the `processed_at` timestamp along with surrounding event IDs. (Not applicable to an interrupt sent at the budget cap - that event is never persisted, so there is nothing to locate.)

### Reaching a session budget

A session created with a budget (see `shared/managed-agents-core.md` § Session budgets) pauses instead of overspending. Before every model request the platform checks whether consumed list cost has reached the cap and pauses the thread if it has, and the session goes idle with `stop_reason: budget_reached` rather than terminating. On the stream, the pause arrives as three events, in order:

1. `session.thread_status_idle` with `stop_reason: budget_reached`, for each thread as it pauses. When a thread's final request both crosses the cap and finishes its turn, that thread reports `stop_reason: end_turn` while the session still reports `budget_reached` - key on the **session-level** `stop_reason`, not thread-level ones, to detect the pause.
2. `session.usage` - a snapshot of the session's cumulative usage and tracked list cost.
3. `session.status_idle` with `stop_reason: budget_reached`. The `session.usage` event always immediately precedes this idle.

While at the cap the session accepts **only settle events** (`user.tool_confirmation`, `user.tool_result`, `user.custom_tool_result`, `user.interrupt`); anything that starts new work, including `user.message`, is a 400 naming that list. A `user.interrupt` sent while the session is paused at its budget (all threads paused at the cap) is accepted and ignored: it does not appear in the event list and changes nothing. Raise or remove the budget to continue. When one thread waits on a tool ask and another is paused at the cap, the session-level `stop_reason` is `requires_action`, not `budget_reached` - settling the ask doesn't trigger a model request, so respond as usual. With a workflow run open, see `shared/managed-agents-multiagent.md` § Dynamic workflows: an interrupt at the cap ends no run (the budget has already paused them), and each run the budget pauses gets `workflow_run.status_idle`, then `workflow_run.status_running` when it resumes.

**No event you send resumes a session paused at its cap.** Update the session's budget instead: change it to a value above the consumed list cost (higher or lower than the old cap), or remove it with `"budget": null`. An accepted update resumes the paused work automatically.

**`session.usage`** carries the session's cumulative token totals, `list_cost` (`{amount, currency}`, rounded to the nearest cent), `active_seconds` (concurrent-thread overlap counted once - the figure runtime cost is priced on), `server_tool_use` counts (`web_search_requests`, and `web_fetch_requests` - informational, currently always 0 since web fetch is not metered), and an echo of the session's `budget` when one is set. It appears in the events list and the session stream - a stream reader sees the final cost of the work that hit the cap without an extra fetch; child threads' own streams do not carry it. The same totals live on the session object's `usage` field, and each thread's own `usage` carries per-thread `list_cost` and `active_seconds` - but per-thread costs do **not** sum to the session total: the session figure additionally includes session running time and each figure is rounded independently, so the session figure is the authoritative one. To enforce a spend limit, set a budget rather than polling usage and interrupting the session yourself - the platform's gate runs before each model request.

### Event payloads

some events carry useful metadata beyond the status change itself:

`session.status_idle` - includes a `stop_reason` field which elaborates on why the session stopped and what type of further action is required by the user.
```json
{
  "id": "sevt_456",
  "processed_at": "2026-04-07T04:27:43.197Z",
  "stop_reason": {
    "event_ids": [
      "sevt_123"
    ],
    "type": "requires_action"
  },
  "type": "status_idle"
}
```

`span.model_request_end` contains a `model_usage` field for cost tracking and efficiency analysis:

```json
{
  "type": "span.model_request_end",
  "id": "sevt_456",
  "is_error": false,
  "model_request_start_id": "sevt_123",
  "model_usage": {
    "cache_creation_input_tokens": 0,
    "cache_read_input_tokens": 6656,
    "input_tokens": 3571,
    "output_tokens": 727
  },
  "processed_at": "2026-04-07T04:11:32.189Z"
}
```

**`agent.thread_context_compacted`** - emitted when the conversation history was summarized to fit context. Includes `pre_compaction_tokens` so you know how much was squeezed:

```json
{
  "id": "sevt_abc123",
  "processed_at": "2026-03-24T14:05:15.787Z",
  "type": "agent.thread_context_compacted"
}
```

### Archive and delete

Leave sessions in place after a run: they're the user's debugging record in the Console session viewer. Archive (`client.beta.sessions.archive(sessionId)`: read-only, no unarchive) or delete (`client.beta.sessions.delete(sessionId)`: permanent) only when the user explicitly asks.

> Archiving an agent or environment is permanent too, and new sessions can't reference it. See `shared/managed-agents-overview.md` -> Common Pitfalls.


