# Managed Agents - Memory Stores

> **Public beta.** Memory stores ship under the `agent-memory-2026-07-22` beta header; the SDK sets it automatically on all `client.beta.memory_stores.*` calls. Don't add `managed-agents-2026-04-01` to these calls - sending both headers on a memory store request returns a 400. Attaching a store to a session is a session call and still uses `managed-agents-2026-04-01`. If `client.beta.memory_stores` is missing, upgrade to the latest SDK release.

By default, a session can't see what the agent learned in earlier sessions. A **memory store** is a workspace-scoped collection of small text documents that persists across sessions. When a store is attached to a session (via `resources[]`), it is mounted into the container as a filesystem directory; the agent reads and writes it with the ordinary file tools, and a system-prompt note tells it the mount is there.

Every mutation to a memory produces an immutable **memory version** (`memver_...`), giving you an audit trail and point-in-time rollback/redact.

> Warning: **Never store credentials, API keys, or tokens in memory stores.** Memories persist across sessions and are returned verbatim into future contexts - a key written once is replayed into every later session that mounts the store. Use vault `environment_variable` credentials instead (`shared/managed-agents-tools.md` -> Vaults). If a secret has already been written, delete the memory and redact the affected versions (see "Redact a version" below).

## Object model

| Object | ID prefix | Scope | Notes |
| --- | --- | --- | --- |
| Memory store | `memstore_...` | Workspace | Attach to sessions via `resources[]` |
| Memory | `mem_...` | Store | One text file, addressed by `path` (<= 100KB each - prefer many small files) |
| Memory version | `memver_...` | Memory | Immutable snapshot per mutation; `operation` in `created` / `modified` / `deleted` |

## Create a store

`description` is passed to the agent so it knows what the store contains - write it for the model, not for humans.

```python
store = client.beta.memory_stores.create(
    name="User Preferences",
    description="Per-user preferences and project context.",
)
print(store.id)  # memstore_01Hx...
```

Other SDKs: TypeScript `client.beta.memoryStores.create({...})`; Go `client.Beta.MemoryStores.New(ctx, ...)`. See `shared/managed-agents-api-reference.md` -> SDK Method Reference for the full per-language table.

Stores support `retrieve` / `update` / `list` (with `include_archived`, `created_at_{gte,lte}` filters) / `delete` / **`archive`**. An archived store can't be attached to new sessions, its memories can't be created or updated, and the store itself can't be updated; no unarchive. Through the API you can still read and delete its memories, redact past versions, and delete the store. Existing session attachments continue, but the store rejects new memory writes.

### Seed with content (optional)

Pre-load reference material before any session runs. `memories.create` creates a memory at the given `path`; if a memory already exists there the call returns `409` (`memory_path_conflict_error`, with the `conflicting_memory_id`). The store ID is the first positional argument.

```python
client.beta.memory_stores.memories.create(
    store.id,
    path="/formatting_standards.md",
    content="All reports use GAAP formatting. Dates are ISO-8601...",
)
```

## Attach to a session

Memory stores go in the session's `resources[]` array alongside `file` and `github_repository` resources (see `shared/managed-agents-environments.md` -> Resources). Memory stores attach at **session create time only** - `sessions.resources.add()` does not accept `memory_store`. Sessions on **self-hosted** environments attach them the same way (and `memory_store` is the *only* resource type those environments accept) - see the self-hosted note below.

```python
session = client.beta.sessions.create(
    agent=agent.id,
    environment_id=environment.id,
    resources=[
        {
            "type": "memory_store",
            "memory_store_id": store.id,
            "access": "read_write",  # or "read_only"; default is "read_write"
            "instructions": "User preferences and project context. Check before starting any task.",
        }
    ],
)
```

| Field | Required | Notes |
| --- | --- | --- |
| `type` | Yes | `"memory_store"` |
| `memory_store_id` | Yes | `memstore_...` |
| `access` | - | `"read_write"` (default) or `"read_only"` - enforced at the filesystem level on the cloud mount; on self-hosted sandboxes enforced by the worker's `write`/`edit` tools and by the upload path (see below) |
| `instructions` | - | Session-specific guidance for this store, in addition to the store's `name`/`description`. <= 4,096 chars. |

**Max 8 memory stores per session.** Attach multiple when different slices of memory have different owners or lifecycles - e.g. one read-only shared-reference store plus one read-write per-user store, or one store per end-user/team/project sharing a single agent config.

### How the agent sees it (FUSE mount)

Each attached store is mounted in the session container at `/mnt/memory/<store-name>/`. The agent interacts with it using the standard file tools (`bash`, `read`, `write`, `edit`, `glob`, `grep`) - there are no dedicated memory tools. On cloud sandboxes `access: "read_only"` makes the mount read-only at the filesystem level (on self-hosted sandboxes it is enforced by the worker's `write`/`edit` tools and the upload path - see below); `"read_write"` allows the agent to create, edit, and delete files under it. A short description of each mount (name, path, `instructions`, access) is automatically injected into the system prompt so the agent knows the store exists without you having to mention it.

Writes the agent makes under the mount are persisted back to the store and produce memory versions just like host-side `memories.update` calls.

**Self-hosted sandboxes: a synced local copy, not a live mount.** On a `self_hosted` environment the SDK worker (`EnvironmentWorker` - Python, TypeScript, Go; the `ant` CLI worker does not mount stores) downloads each attached store to the same `/mnt/memory/<store-name>/` path and reconciles it with the store on an interval, so writes are visible to other sessions only after sync, conflicts resolve in favor of the store, and `read_only` is enforced by the worker's tools rather than the filesystem (`bash` can still alter the local copy). Everything else - sync interval, per-session `secret`, host prep, troubleshooting - lives in `shared/managed-agents-self-hosted-sandboxes.md` § Memory stores. Not available on self-hosted environments on Claude Platform on AWS or Claude Models on Google Cloud (Anthropic managed).

## Manage memories directly (host-side)

Use these for review workflows, correcting bad memories, or seeding stores out-of-band.

### List

Returns `Memory | MemoryPrefix` entries - a `MemoryPrefix` (`type: "memory_prefix"`, just a `path`) is a directory-like node when listing hierarchically. Use `path_prefix` to scope (include a trailing slash: `"/notes/"` matches `/notes/a.md` but not `/notes_backup/old.md`) and `depth` to bound the tree walk. Pass `view="full"` to include `content` in each item; the default `"basic"` returns metadata only.

```python
for m in client.beta.memory_stores.memories.list(store.id, path_prefix="/"):
    if m.type == "memory":
        print(f"{m.path}  ({m.content_size_bytes} bytes, sha={m.content_sha256[:8]})")
    else:  # "memory_prefix"
        print(f"{m.path}/")
```

### Read

```python
mem = client.beta.memory_stores.memories.retrieve(memory_id, memory_store_id=store.id)
print(mem.content)
```

`retrieve` defaults to `view="full"` (content included); `view` matters mainly on list endpoints.

### Create vs. update

| Operation | Addressed by | Semantics |
| --- | --- | --- |
| `memories.create(store_id, path=..., content=...)` | **Path** | Create at `path`. `409` (`memory_path_conflict_error`, includes `conflicting_memory_id`) if the path is already occupied. |
| `memories.update(mem_id, memory_store_id=..., path=..., content=...)` | **`mem_...` ID** | Mutate existing memory. Change `content`, `path` (rename), or both. Renaming onto an occupied path returns the same `409 memory_path_conflict_error`. |

```python
mem = client.beta.memory_stores.memories.create(
    store.id,
    path="/preferences/formatting.md",
    content="Always use tabs, not spaces.",
)

client.beta.memory_stores.memories.update(
    mem.id,
    memory_store_id=store.id,
    path="/archive/2026_q1_formatting.md",  # rename
)
```

### Optimistic concurrency (precondition on `update`)

`memories.update` accepts a `precondition` so you can read -> modify -> write back without clobbering a concurrent writer. The only supported type is `content_sha256`. On mismatch the API returns `409` (`memory_precondition_failed_error`) - re-read and retry against fresh state.

```python
client.beta.memory_stores.memories.update(
    mem.id,
    memory_store_id=store.id,
    content="CORRECTED: Always use 2-space indentation.",
    precondition={"type": "content_sha256", "content_sha256": mem.content_sha256},
)
```

### Delete

```python
client.beta.memory_stores.memories.delete(mem.id, memory_store_id=store.id)
```

Pass `expected_content_sha256` for a conditional delete.

## Audit and rollback - memory versions

Every mutation creates an immutable `memver_...` snapshot. Versions accumulate for the lifetime of the parent memory; `memories.retrieve` always returns the current head, the version endpoints give you history.

| Operation that triggers it | `operation` field on the version |
| --- | --- |
| `memories.create` at a new path | `"created"` |
| `memories.update` changing `content`, `path`, or both (or an agent-side write to the mount) | `"modified"` |
| `memories.delete` | `"deleted"` |

Each version also records `created_by` - an actor object with `type` in `session_actor` / `api_actor` / `user_actor` - and, after redaction, `redacted_at` + `redacted_by`.

### List versions

Newest-first, paginated. Filter by `memory_id`, `operation`, `session_id`, `api_key_id`, or `created_at_gte` / `created_at_lte`. Pass `view="full"` to include `content`; default is metadata-only.

```python
for v in client.beta.memory_stores.memory_versions.list(store.id, memory_id=mem.id):
    print(f"{v.id}: {v.operation}")
```

### Retrieve a version

```python
version = client.beta.memory_stores.memory_versions.retrieve(
    version_id, memory_store_id=store.id
)
print(version.content)
```

### Redact a version

Scrubs content from a historical version while preserving the audit trail (actor + timestamps). Clears `content`, `content_sha256`, `content_size_bytes`, and `path`; everything else stays. Use for leaked secrets, PII, or user-deletion requests.

```python
client.beta.memory_stores.memory_versions.redact(version_id, memory_store_id=store.id)
```

## Endpoint reference

See `shared/managed-agents-api-reference.md` -> Memory Stores / Memories / Memory Versions for the full HTTP method/path tables. Raw HTTP base path:

```
POST   /v1/memory_stores
POST   /v1/memory_stores/{memory_store_id}/archive
GET    /v1/memory_stores/{memory_store_id}/memories
POST   /v1/memory_stores/{memory_store_id}/memories/{memory_id}
GET    /v1/memory_stores/{memory_store_id}/memory_versions
POST   /v1/memory_stores/{memory_store_id}/memory_versions/{version_id}/redact
```

For cURL examples and the CLI (`ant beta:memory-stores ...`), fetch the Memory URL in `shared/live-sources.md` -> Managed Agents.
