# Managed Agents - Multiagent Sessions

A coordinator agent can delegate to other agents within one session. All agents **share the container and filesystem**; each runs in its own **thread** - a context-isolated event stream with its own conversation history, model, system prompt, tools, MCP servers, and skills (from that agent's own config). Threads are persistent: the coordinator can send a follow-up to a subagent it called earlier and that subagent retains its prior turns.

The SDK sets the `managed-agents-2026-04-01` beta header automatically on all `client.beta.{agents,sessions}.*` calls; no additional header is required for multiagent.

---

## When to use it - start with `self`, then add cheaper workers

**If the agent's work splits into independent pieces** - several sources to research, many files or records to process, anything shaped like "look into N things, then summarize" - or one piece would fill its context with reading, **use a multiagent session instead of one long single-threaded loop.** Each delegated piece runs in its own thread with a fresh context window, threads run in parallel in the same container, and only each subagent's report comes back, so the coordinator's context stays small. There is no orchestration code to write: the coordinator is given delegation tools automatically and decides when to use them, and your client still creates one session and reads one stream. Give every such agent dynamic workflows as well, with a `system` prompt line saying when to start a workflow run: a run handles work with many pieces, such as hundreds of documents, better than a roster - see § Dynamic workflows below.

**Not for one question at a time.** An agent that answers questions or solves problems one at a time (Q&A over documents, a tutoring solver, a support agent) works out each answer itself: no roster of extra solvers, checkers, voters or auditors that redo or grade the same answer, and no client-side second pass - a re-check loop, another session or another model call - that checks it, votes on it or asks for another answer. This holds however strongly the request stresses accuracy; each extra pass multiplies the cost of every answer. A check in your own code that calls no model - such as confirming each cited quote appears word for word in the source - is fine, and so is sending an answer that fails it back to the same session a few times at most. For accuracy, give the agent the documents and tools it needs, tell it in its `system` prompt to check its own work before it replies, and raise its effort above the model's default (`model: {"id": ..., "effort": ...}` - `shared/managed-agents-core.md` § Effort on the agent model); on Claude Fable 5.2 and Claude Mythos 5.2, go above `high` only where a gain is measured. An advisor the agent consults mid-turn (§ Advisor) is a separate choice, not an extra pass. If the user explicitly asks for a checker, build it and say what it adds to the cost of every answer. A roster or a workflow run is for a question whose work splits into independent pieces: if one question needs many sources or files read, delegating that reading to copies of the agent is still fine (Step 1, but with `workflows: {"type": "disabled"}` and without Step 1's run sentence in the `system` prompt). Only a question that spans hundreds of documents keeps workflows on. This exception is for one agent delegating a question's reading to itself: a team of helpers or specialists that the user asks for is a team, with workflows on, even when it works on one item at a time.

**Step 1 - the smallest useful roster is the agent itself.** Add a `multiagent` block whose only roster entry is `{"type": "self"}`. The coordinator can then hand self-contained sub-tasks to copies of itself - same model, system prompt, and tools, minus the ability to delegate further - and combine what they report. Workflows stay on, so its `system` prompt also says when to start a workflow run (§ Dynamic workflows).

```python
agent = client.beta.agents.create(
    name="Research assistant",
    description="Researches a question end to end. A copy can be spawned to own one well-scoped sub-question.",
    model="claude-opus-5-6",
    system="You are a research assistant. When a request splits into independent sub-questions, delegate each to a copy of yourself, one self-contained task per copy, then verify and combine their reports. When a request needs dozens of sources read, start a workflow run that reads them in parallel and combines the findings.",
    tools=[{"type": "agent_toolset_20260401",
            "default_config": {"permission_policy": {"type": "auto"}},
            "configs": [{"name": n, "enabled": True} for n in ("web_fetch", "web_search")]}],  # research needs the web
    multiagent={"type": "multiagent_20261001",
                "subagents": {"type": "enabled", "predefined_agents": [{"type": "self"}]},
                "workflows": {"type": "enabled"}},
)

session = client.beta.sessions.create(
    agent=agent.id, environment_id=env.id, async_tools={"type": "enabled"},
    budget={"type": "limit", "max_list_cost": {"amount": "2500", "currency": "USD"}},  # $25.00 cap, runs included
)
```

**Step 2 - move the reading-heavy work to a cheaper model.** Delegated research work is mostly searching, reading, and extracting: many input tokens, little hard reasoning. Create a second agent on a smaller current-generation model (Claude Haiku 5.5, or Claude Sonnet 5.6 when the worker needs more judgment) with a narrow `system` prompt and only the tools it needs, and list it next to `self`. A roster entry is only a reference: the worker runs on its own `model`, `system`, and `tools`, and its tokens are billed at its own model's rates. The large model spends its tokens on planning, checking, and synthesis; the small model does the bulk reading.

```python
worker = client.beta.agents.create(
    name="Web researcher",
    description="Fast, low-cost, read-only researcher. Give it one well-scoped question; it searches, reads, and reports findings with sources.",
    model="claude-haiku-5-5",
    system="Answer exactly the question you are given. Search and read as much as you need, then report concise findings with a source URL or file path for every claim.",
    tools=[{
        "type": "agent_toolset_20260401",
        "default_config": {"enabled": False, "permission_policy": {"type": "auto"}},
        "configs": [{"name": n, "enabled": True} for n in ("read", "glob", "grep", "web_fetch", "web_search")],
    }],
)

lead = client.beta.agents.create(
    name="Research lead",
    description="Plans and synthesizes research. A copy can be spawned to own one large sub-analysis.",
    model="claude-opus-5-6",
    system="Plan the work. Delegate each independent, reading-heavy question to Web researcher, one self-contained task per spawn, several in parallel. When there are more questions than a few spawns can cover, start a workflow run that gives each to Web researcher. Keep verification and the final synthesis for yourself; spawn a copy of yourself only for a sub-analysis that needs your full capability.",
    tools=[{"type": "agent_toolset_20260401",
            "default_config": {"permission_policy": {"type": "auto"}},
            "configs": [{"name": n, "enabled": True} for n in ("web_fetch", "web_search")]}],  # the lead verifies sources itself
    multiagent={"type": "multiagent_20261001",  # reading goes to the cheaper worker, in threads and in runs
                "subagents": {"type": "enabled", "predefined_agents": [worker.id, {"type": "self"}],
                              "inline_agents": {"type": "disabled"}},
                "workflows": {"type": "enabled", "predefined_agents": [worker.id],
                              "inline_agents": {"type": "disabled"}}},
)
```

**Step 3 - add dedicated specialists.** When the sub-tasks call for different skills, give each its own agent - its own model, a narrow `system` prompt, and only the tools it needs - and roster them by ID next to `self`. Here the lead makes a change itself, sends the same review brief to several read-only reviewer threads for independent passes (one rostered agent can be spawned many times), and hands a test writer a self-contained brief; it then de-duplicates the findings, checks each against the code, and keeps the fix and the summary for itself.

```python
reviewer = client.beta.agents.create(
    name="Concurrency reviewer",
    description="Read-only reviewer for race conditions, deadlocks, lost updates, and retry/idempotency bugs. Give it the changed file paths and the invariants that must hold; it reports findings with file:line evidence. Spawn several on the same change for independent reviews.",
    model="claude-sonnet-5-6",
    system="Review only the files you are pointed at. Look for concurrency bugs: unsynchronized shared state, lock ordering, non-atomic read-modify-write, retries without idempotency. Report each finding as file:line, the interleaving that triggers it, and a suggested fix; say plainly if you found none.",
    tools=[{"type": "agent_toolset_20260401", "default_config": {"enabled": False, "permission_policy": {"type": "auto"}},
            "configs": [{"name": n, "enabled": True} for n in ("read", "glob", "grep")]}],
)
test_writer = client.beta.agents.create(
    name="Test writer",
    description="Writes and runs tests. Give it the module path, the behavior to pin down, and the test command; it adds test files, runs them, and reports results with output.",
    model="claude-sonnet-5-6",
    system="Write focused tests for the behavior you are given, run them with the command you are given, and report pass/fail, the relevant output, and the paths of files you added. Do not edit non-test code; if the code under test looks wrong, report that instead.",
    tools=[{"type": "agent_toolset_20260401", "default_config": {"enabled": True, "permission_policy": {"type": "auto"}},
            "configs": [{"name": n, "enabled": False} for n in ("web_fetch", "web_search")]}],
)
lead = client.beta.agents.create(
    name="Engineering lead",
    description="Plans and makes code changes and integrates specialist reports. A copy can be spawned to own one independent change.",
    model="claude-opus-5-6",
    system="Make the change yourself. Then, in parallel, send the changed paths and invariants to three Concurrency reviewers and the module path and test command to Test writer. When the change touches more files than three reviewers can cover, start a workflow run that gives each file to a Concurrency reviewer instead. Merge and de-duplicate the reviewers' findings, check each against the code before acting on it, fix, and have Test writer re-run. Keep design decisions and the final summary for yourself.",
    tools=[{"type": "agent_toolset_20260401",
            "default_config": {"permission_policy": {"type": "auto"}},
            "configs": [{"name": n, "enabled": False} for n in ("web_fetch", "web_search")]}],
    multiagent={"type": "multiagent_20261001",  # only the listed agents, no inline ones
                "subagents": {"type": "enabled", "predefined_agents": [reviewer.id, test_writer.id, {"type": "self"}],
                              "inline_agents": {"type": "disabled"}},
                "workflows": {"type": "enabled", "predefined_agents": [reviewer.id],
                              "inline_agents": {"type": "disabled"}}},
)
```

The same shape fits a pipeline of different specialists: a fast document extractor (for example on Claude Haiku 5.5) that writes one JSON file per input document, a verifier that checks each file against its source, and a lead that applies the corrections and writes the final table to `/mnt/session/outputs/`. Put the input and output paths in every task: threads share the container's filesystem, not each other's conversation.

- **Good fits:** parallel research across sources; reading large amounts of material without filling the coordinator's context; specialists with narrow prompts and tool sets rather than one agent carrying every tool. **Poor fit:** a small single-step task - every delegation costs a round-trip and a re-briefing.
- **Write `name` and `description` for the coordinator to read.** The coordinator chooses whom to spawn from each roster entry's name and description (the `self` entry is listed under the coordinator's own name), so say what each agent is good at and what to hand it. Names must be unique across the roster; don't name an agent `self`.
- **Say how to delegate in the coordinator's `system` prompt** - what to hand off and to whom, how many at once, what to keep for itself, and what is too small to be worth delegating (the *Delegating to subagents* sample prompt in `shared/model-migration.md` is a starting point). Subagents see none of the coordinator's conversation, so each task must carry the paths, constraints, and report format it needs. Spawning returns immediately; the subagent's report arrives in a later coordinator turn.
- **Web tool domain lists layer, never widen.** A roster agent's `web_search` / `web_fetch` calls are bound by its own `allowed_domains` / `blocked_domains`, by those of every agent that called it, and by the coordinator's current lists (allow-lists intersect, block-lists union). Keep each roster agent's allow-list inside the coordinator's - disjoint lists leave the tool present but every call fails `url_not_allowed`. See `shared/managed-agents-tools.md` § Web search & web fetch settings.
- **Dynamic workflows on every team.** Workflows are on by default on this type; keep them on and say in the `system` prompt which tasks start a workflow run, for work like reviewing hundreds of documents, cross-checking many sources, or repeating the same step across many items - see § Dynamic workflows below.
- **Limits:** up to 20 roster entries (at most one `self`; each rostered agent can be spawned many times), one level of delegation (a roster member must not have its own `multiagent`), and at most 25 child threads per session, idle ones included - archive finished threads if a long session needs more (see *Interrupting and archiving threads* below).

The sections below are the reference for rosters, threads, events, and client-side handling; the platform guide is `https://platform.claude.com/docs/en/managed-agents/multiagent-orchestration.md`.

---

## Declare the roster on the coordinator

`multiagent` is a **top-level field** on `agents.create()` / `agents.update()` - **not** a `tools[]` entry. Its type is `multiagent_20261001`; `subagents.predefined_agents` lists up to 20 roster entries. Dynamic workflows are on unless `workflows` is `{"type": "disabled"}`; write `{"type": "enabled"}` and add the `system` prompt line that says when to start a run, unless the user has said not to use workflows or asked to keep the agent's cost down (§ Dynamic workflows). The roster is resolved from the coordinator's config, so `sessions.create()` needs nothing for it; with workflows on, give the session a budget (`shared/managed-agents-core.md` § Session budgets).

```python
orchestrator = client.beta.agents.create(
    name="Engineering lead",
    model="claude-opus-5-6",
    system="You coordinate engineering work. Delegate code review to the reviewer and test writing to the test agent. For a change across many files, start a workflow run that reviews them in parallel.",
    tools=[{"type": "agent_toolset_20260401",
            "default_config": {"permission_policy": {"type": "auto"}},
            "configs": [{"name": n, "enabled": False} for n in ("web_fetch", "web_search")]}],
    multiagent={
        "type": "multiagent_20261001",
        "subagents": {
            "type": "enabled",
            "predefined_agents": [
                reviewer.id,                                            # bare string - latest version
                {"type": "agent", "id": test_writer.id, "version": 4},  # pinned version
                {"type": "self"},                                       # the coordinator itself
            ],
            "inline_agents": {"type": "disabled"},                      # only the listed agents
        },
        "workflows": {"type": "enabled", "predefined_agents": [reviewer.id],
                      "inline_agents": {"type": "disabled"}},           # runs use the reviewer too
    },
)

session = client.beta.sessions.create(
    agent=orchestrator.id, environment_id=env.id, async_tools={"type": "enabled"},
    budget={"type": "limit", "max_list_cost": {"amount": "2500", "currency": "USD"}},
)
```

| Roster entry | Shape | Notes |
|---|---|---|
| String shorthand | `"agent_abc123"` | References the latest version of a stored agent. |
| Agent reference | `{type: "agent", id, version?}` | Omit `version` to pin the latest at coordinator save time. |
| Self | `{type: "self"}` | The coordinator can spawn copies of itself. |

An advisor is not a roster entry: it is the `advisor` member (§ Advisor). `subagents.inline_agents` (on by default) also lets the agent delegate to agents it defines itself, which run on the coordinator's model with all its tools. When the roster is there to pin cheaper workers or narrow tool sets, set it to `{"type": "disabled"}` to keep the agent to the listed ones, and, when workflows are on, do the same under `workflows`, listing those workers in `workflows.predefined_agents`.

If the session was created with `agent_with_overrides` (see `shared/managed-agents-core.md` -> Override agent configuration for a session), those overrides apply to the **coordinator and its `self` copies**. Roster agents referenced by ID always use their own as-created configuration - overrides do not propagate to them.

The coordinator's thread receives delegation tools for working the roster: `list_agents` (see the roster) and `send_to_agent` (task or message a member). Up to **20 unique agents** in the roster; the coordinator may spawn **multiple copies** of each. **One level of delegation only** - and it is enforced rather than silently flattened: rostering an agent that itself has `multiagent` set (`multiagent_20261001` or the older `coordinator`) fails the create or update with a validation error.

**Inference geo pins must be roster-uniform.** When agents pin an inference geography (`model.inference_geo` - see `shared/managed-agents-core.md` § Pinning inference geography), the coordinator's pin and every roster member's must all be the same value or all be unset. A mismatched roster is a 400 validation error, both when the agent is saved and when a session-create `model` override changes any of the pins.

**Moving off the `coordinator` type.** The older `coordinator` type (`{"type": "coordinator", "agents": [...]}`) delegates only to the agents it lists and can't start workflow runs. To move an agent off it, send the whole block in one `agents.update()`:
- the `multiagent_20261001` type, with the `agents` entries as `subagents.predefined_agents` (same forms), an advisor entry as `advisor: {"type": "enabled", "model": ...}`, and `workflows: {"type": "enabled"}`, unless the user has said not to use workflows or asked to keep the agent's cost down (send the `system` prompt line that says when to start a run in the same update, and tell the user as § Dynamic workflows says);
- `subagents.inline_agents: {"type": "disabled"}`, to keep it to the listed agents as before, and, when workflows are on, the same under `workflows`, listing those agents in `workflows.predefined_agents`;
- if the advisor was the only entry, `subagents` and `workflows` both `{"type": "disabled"}` instead: that agent does its own work.

A change of type replaces the whole block, so a member you leave out takes its default; existing sessions keep the old block.

On Amazon Bedrock, `multiagent` takes only the `coordinator` type (`{"type": "coordinator", "agents": [...]}`), and advisor models are not available. Elsewhere, `multiagent_20261001` needs the `managed-agents-2026-04-01` beta header. If the API rejects the type, show the user the error, and don't change the beta headers the code sends.

---

## Dynamic workflows - on for every team of agents

Turn on **dynamic workflows** for every agent that uses other agents, and for any job with many pieces - reviewing hundreds of documents, cross-checking many sources, repeating the same step across many items. The agent can then write a **workflow**, a program that runs many agents in phases and combines what they return; the server carries out the workflow in the background as a **workflow run**, so the agent can keep working or end its turn while the run goes on. This is `multiagent: {"type": "multiagent_20261001", "workflows": {"type": "enabled"}}` on the Managed Agents agent you are writing code for - not Claude Code's own dynamic workflows (its `Workflow` tool).

**If the user has said not to use workflows, or asked to keep the agent's cost down** ("keep it cheap") - in the request, or at any point while you build - leave them off, and say in your closing reply that they are off and how to turn them on. Write `workflows: {"type": "disabled"}`, because workflows are on by default on the `multiagent_20261001` type. A general description of the job is not such a request, and a user who has said nothing about dynamic workflows has not said no: for any team of agents, turn them on.

**What to tell the user.** When you turn dynamic workflows on, on a new agent or one you move or update, say in your closing reply that they are on, what they do for this job (many agents work through its pieces in phases, in the background; when there are more pieces than the roster can run at once, a run finishes them without batching), that every agent in a run uses tokens, so the session needs a budget, and how to turn them off (`workflows: {"type": "disabled"}`).

**An agent can run dynamic workflows with or without a roster and an advisor.** A run's workflow can use the agents you list in `workflows.predefined_agents` and define agents of its own; it doesn't use the roster.
- **Roster** (`subagents.predefined_agents`, above): the agent hands well-scoped tasks to cheaper workers or specialists with their own system prompts and tools. Each agent works in its own session thread, which you can list and stream, and the agent can also have an advisor.
- **Dynamic workflows** (`"workflows": {"type": "enabled"}`, on with or without a roster): the agent starts a run when its `system` prompt says the task calls for one - work with many pieces, parallel work, or a long task that should finish sooner. Tasks with more pieces than a session's 25 child threads can hold at once always call for one: a roster would have to run them in batches. The workflow can run the agents listed in `workflows.predefined_agents` and agents it defines (see "What a run's agents get", below). You follow the run by its phases and can read each of its threads.
- **Neither:** simple or single-step agents, and agents that answer one question at a time when answering needs no fan-out (one that delegates a question's reading to copies of itself gets a roster with workflows disabled; a team of helpers or specialists the user asks for still gets workflows). Every agent in a run uses tokens, so set a session budget when they are on (below).

**To turn it on,** set `multiagent` to the `multiagent_20261001` type with `workflows` enabled. Workflows default to enabled on that type, but write it out. To let a run's workflow use agents you've already created, list them: `workflows: {"type": "enabled", "predefined_agents": [...]}` (up to 20, same entry forms as `subagents.predefined_agents`). `workflows.inline_agents` (default `{"type": "enabled"}`) set to `{"type": "disabled"}` stops the workflow from defining its own agents; the list then needs at least one agent, or the request is a 400. `subagents` works the same way: `subagents: {"type": "enabled", "predefined_agents": [...]}` is the roster (optional, up to 20), and `subagents.inline_agents` (default `{"type": "enabled"}`) lets the agent also delegate to agents it defines itself; set to `{"type": "disabled"}`, the roster needs at least one agent, or the request is a 400. For an advisor, add `advisor: {"type": "enabled", "model": ...}` to the same block. On this type the advisor is only the `advisor` member - never a `{"type": "advisor"}` entry in `subagents.predefined_agents`. On create, a member you omit takes its default (`workflows` and `subagents` enabled, `advisor` disabled):

```python
agent = client.beta.agents.create(
    name="Contract Reviewer",
    model="claude-opus-5-6",
    system="You review contracts. When you're asked to review more than a few contracts, start a workflow run that reads them in parallel and combines the findings. Review one or two contracts yourself, without a run.",
    tools=[{"type": "agent_toolset_20260401",
            "default_config": {"permission_policy": {"type": "auto"}},
            "configs": [{"name": n, "enabled": False} for n in ("web_fetch", "web_search")]}],
    multiagent={"type": "multiagent_20261001", "workflows": {"type": "enabled"}},
)
```

In TypeScript:

```typescript
const agent = await client.beta.agents.create({
  name: "Contract Reviewer",
  model: "claude-opus-5-6",
  system: "You review contracts. When you're asked to review more than a few contracts, start a workflow run that reads them in parallel and combines the findings. Review one or two contracts yourself, without a run.",
  tools: [{
    type: "agent_toolset_20260401",
    default_config: { permission_policy: { type: "auto" } },
    configs: [{ name: "web_fetch", enabled: false }, { name: "web_search", enabled: false }],
  }],
  multiagent: { type: "multiagent_20261001", workflows: { type: "enabled" } },
});
```

In an `ant apply` agent file, the same `multiagent` block goes in the YAML frontmatter.

**Use the SDK's own types.** The SDK release that adds dynamic workflows has types for the `multiagent_20261001` block (`BetaManagedAgentsMultiagent20261001Params` in Python and TypeScript) and for every `workflow_run.*` event. On an older release, ask the user to upgrade the SDK (Python needs 1.13.0 or later; a 0.x project upgrades with `python/claude-api/sdk-upgrade.md`); if they decline, or no release has the types yet, build the request via cURL / `ant` and leave a note to upgrade. Don't cast the block or the events, or silence the type checker, to make an older SDK accept them.

**With workflows on, always add a system-prompt line that says when to start a run.** You describe the work in a `user.message`; the agent writes the workflow and decides whether to start a run, so there is no API call that starts one. Turning workflows on gives the agent the ability to start runs, but it should also be prompted to use it. The contract-review agent above uses this system prompt:

```text
You review contracts. When you're asked to review more than a few contracts, start a workflow run that reads them in parallel and combines the findings. Review one or two contracts yourself, without a run.
```

To adapt it, name the kinds of tasks in the agent's domain that call for a run, such as scanning a whole repository or checking many sources, and the small tasks the agent should do itself. Keep runs to the tasks that need them - never "always use a workflow run" - because every agent in a run uses tokens. A user can also ask for a run in a `user.message`.

**The system prompt can also shape how a run does the work.** The agent writes the workflow from what its prompt says, so add lines like these when the job calls for them, worded for the agent's domain (to improve on a run that has already happened, first follow "Read the workflow before you change anything", below):
- **A second look, when a miss is costly** (the user stresses accuracy or completeness, or the job is a review, an audit or research): "In a run, use one agent per contract. Then have a second agent review every contract, not only the flagged ones, and look for what the first one missed. Anything that fails review is redone and reviewed again." Reading in parallel and combining gives speed and coverage; the review of every item is what raises quality. It also adds about one more agent per item: say so in your closing reply. When a job with reviews could go over the run's limit of 1,000 (§ Limits), have each agent take several items. Leave it out when the user wants the job cheap or fast. This is about the items of a run: it doesn't change "Not for one question at a time" (above).
- **When an agent fails:** "One agent failing must not fail the run. List a contract whose agent failed as not covered."
- **The date and time:** a run's agents don't know them. "Take the current time inside the workflow and give the date and time to every agent." Today the workflow can read the clock (in UTC; the API doesn't promise it), so this works for an agent that has no `bash`.
- **A time limit:** "Give the run a one-hour time limit." A run's lifetime is 24 hours by default, and the agent can set a shorter one (§ Limits), so ask for a limit a few times longer than the work should take, and under 24 hours.

**Tell the user what you built on.** In your closing reply, say that the agent is built on Claude Managed Agents, and, if you turned dynamic workflows on, say so. If you chose Managed Agents because the project already uses it, or because the user's CLAUDE.md or your memory files say they use it, say so in one sentence.

**What a run's agents get.** Each of a run's threads runs an agent listed in `workflows.predefined_agents` or an agent the workflow defines. A listed agent runs with its own configuration, as a roster agent does when the coordinator delegates to it. An agent the workflow defines gets its system prompt from the workflow and runs on the session agent's model. It gets the session agent's `tools`, `mcp_servers`, and skills (all of them today; the API doesn't promise that), and its tools keep their permission policies. With no list, the workflow defines every agent it runs. The server creates session threads for the run as its workflow needs them (§ Following a run, below).

**Rules:**
- **Updating:** an `agents.update()` that sends the `multiagent_20261001` type to an agent that already has it is merged into the stored block, level by level. Every object you send needs its `type`. A key you omit keeps its stored value. A key you send as `null` goes back to its default, and so does every key inside it. A `predefined_agents` list you send replaces the stored list. A member you send with a `type` other than the stored one (`disabled` to `enabled`, say) is replaced whole, so send its `inline_agents` and `predefined_agents` with it. An update that leaves `multiagent` out keeps it all. An update that changes the type replaces the whole block (§ Declare the roster on the coordinator).
- **Turning it off:** send `workflows: {"type": "disabled"}` in an `agents.update()`; it stays off until an update turns it on again. Don't send `workflows: null`: `null` puts a member back to its default, and the default for `workflows` is enabled.
- **Existing sessions** copy the setting when the session is created; changing the agent later doesn't change them.
- **An agent with `multiagent` set (either type) can't be rostered** by another agent, or listed in another agent's `workflows.predefined_agents`.
- **An agent with a custom tool named `ant__...` accepts only an update that sends `tools` with no `ant__` name** - rename or remove the tool in the update that turns workflows on. A new session whose agent (after any overrides), or an agent in its roster or in `workflows.predefined_agents`, has such a tool is refused with a 400; existing sessions go on.
- **Budget:** set a session budget when you create the session to cap its spend, runs included - you can't add one to an existing session (`shared/managed-agents-core.md` § Session budgets). Runs pause when the session reaches the budget, and runs the budget paused resume when you raise or remove it. The amount is in cents: a `max_list_cost.amount` of `"25000"` is $250.00, not $25,000.

**Following a run.** You follow a run through its events; you don't see the workflow itself or the agent's calls that start and manage runs. These events appear on the primary thread's stream, and listing the session's events returns them too. They have no webhooks.

| Event | Payload highlights |
|---|---|
| `workflow_run.created` | `workflow_run_id` (starts with `wrun_`), the run's `name` (written by the model, or assigned by the server) and `description` (`null` when the workflow gives none), `phases` (the workflow's declared phases, each with an `id`, a `name` and a `description`); a status event follows |
| `workflow_run.status_running` | `workflow_run_id` - the run is running; sent when the run starts to execute, which can be a while after `created`, and again on each resume after a pause at the budget (a resume after an interrupt might not send it; a run that is idle from the start might get `workflow_run.status_idle` first) |
| `workflow_run.status_idle` | `workflow_run_id` - the run was paused, for example at the session budget (the state's name is `idle`); the event doesn't say why, and a pause after an interrupt might not send it |
| `workflow_run.status_ended` | `workflow_run_id`, `result` (a union on `type`: `{"type": "completed"}`, `{"type": "error", "error": {"type": ..., "message": ...}}`, or `{"type": "stopped"}`) - always the run's last status event |
| `workflow_run.error` | `workflow_run_id` (`null` when no run was created), `error` (`type` and `message`, the same fields as `result.error`) - reports a run's error, or a start the server refused. A start at the limit of open runs (10 by default) is refused with `error.type` `max_workflow_runs_error`, which appears only on this event, with `workflow_run_id` `null`. A run that ends with `result.type: "error"` sends this event first, with the same error, and then `workflow_run.status_ended`; keep tracking the run until `status_ended` arrives |
| `workflow_run.phase_started` | `workflow_run_id`, `workflow_run_phase_id` (today always a phase's `id` in `phases`; the event has no name, so look it up there, and fall back to the id) |
| `workflow_run.phase_ended` | `workflow_run_id`, `workflow_run_phase_id`, `phase_started_id` |

- **Switch on `result.type` first:** `result.type` is `completed` when the workflow finished (not a sign the work passed), `stopped` when the agent stopped the run or the session was archived (the event doesn't say which), and `error` when the run couldn't finish. The set of `result.type` values can grow, so treat an unknown one as a run that ended some other way. Only an `error` result has `result.error`, with a `type` and a `message` (a short server-written sentence with no content from the run, safe to log); `status_ended` has no top-level `error` field. `result.error.type` is `timeout_error` when the run's lifetime passed, `program_error` when the workflow failed (its code failed, it let a failure on one of its threads (or in creating one) end the run, or it broke a rule for workflows that is not a limit), `thread_limit_error` when the run went over its thread limit (§ Limits), and `unknown_error` when the server couldn't continue the run, the run went over one of the server's further limits on a workflow, or the session terminated on an unrecoverable error; it can gain new values, so treat an unrecognized one as a generic failure (`result.type` is still `"error"`). A failure of something the session depends on (the model, an MCP server, credentials) comes as `session.error` on the failing thread's stream and doesn't end a run by itself; but if it makes one of the run's threads fail and the workflow lets that end the run, the run ends with `program_error`, so `program_error` doesn't say whether the workflow's own code or a dependency failed.
- **Phases:** `phases` lists the phases the workflow declares, and can be empty. Today the list has all of a run's phases and they run one at a time, in the list's order, each at most once - but the API doesn't promise that, so match a phase's end to its start by `phase_started_id`, not by position, and accept more than one open phase, a started phase that isn't in the list, and listed phases that never start, even in a run that completes (nothing is sent for those). What is promised: every phase that starts also ends, and a phase still open when the run ends gets its `phase_ended` before the run's `workflow_run.status_ended` (after the session is archived, neither arrives on the stream: list the session's events to read them). Tell phases apart by `id`, not `name` - names aren't guaranteed unique. Phase events say which phase is open, not whether its work finished; the run's end event says how the run ended.
- **The run's end reaches the agent off the stream.** After `workflow_run.status_ended`, the server sends the agent an *ending notice* and the agent takes a turn on it; that notice is not an event on any stream, so don't wait for an `agent.thread_message_received` from the run.
- **A run's threads:** the server creates session threads for the run as its workflow needs them; you can list, read, and stream each one like any child thread (§ Threads) but can't send input to it or interrupt it by its ID (to stop a run's threads, ask the agent to stop the run - § Interrupting with runs open). Its `type` is the ordinary `session_thread`. It carries the run's `workflow_run_id`, as does the `session.thread_created` that announces it, so you can group a run's threads. On every other thread, and on the `session.thread_created` that announces it, `workflow_run_id` is `null`. For an agent listed in `workflows.predefined_agents`, its `agent` is that agent's snapshot, as on a roster agent's thread, so only `workflow_run_id` tells it from a delegated thread. For an agent the workflow defines (an inline agent), its `agent` has `type: "inline"` and shows the `name`, `description`, and `system` the workflow gave it; its other fields are what that agent runs with (see "What a run's agents get", above); it has no `id`, `version`, or `multiagent`. No event records the thread's result to the workflow; its `session.thread_status_terminated`, on the primary stream, tells you the thread is done (not whether it returned a result; a run's thread whose status is `idle` can still continue). Its lifecycle events (`session.thread_created` and the `session.thread_status_*` events, but not the message events) are cross-posted to the primary thread and its thread webhooks are sent, as for any child thread - so tell a run thread's status events from the primary thread's by `session_thread_id` - but a run's threads don't count toward the 25-child-thread limit. The server archives each thread no later than the end of its run, and can archive it as soon as it returns its result or the run finishes with it; if a thread is still running or waiting on your client when the server archives it (at the run's end or earlier), the server first stops it, and a call from that thread that still waits on you is void (§ While a run is open). An archived thread has status `terminated`; no need to archive a run's threads yourself, and while its run is open you can't (400 with `error.details.error_code: "workflow_run_open"`, unless the server has already archived the thread).
- **No endpoint lists runs.** After a reconnect, list the session's events with `types[]` set to `workflow_run.created` and `workflow_run.status_ended` to find the open ones; add `workflow_run.status_running` and `workflow_run.status_idle` to see which are idle (an open run's newest status event, once it has one, says running or idle; `status_running` doesn't mean a thread is at work, and a run paused after an interrupt might still show as running).

**When the work is done.** While a run is running the session stays `running` (no `session.status_idle` except one with `requires_action` when no thread is working and one waits on your client), but a paused run doesn't keep the session `running`, so the idle break gate in `shared/managed-agents-client-patterns.md` Pattern 5 can still fire with paused runs open - and a `retries_exhausted` idle (the agent gave up on an error) can come before or after it read a run's notice, and the idle itself doesn't say which: don't count it as done; if the session goes `running` again on its own, the agent is taking its turn on a notice, so wait for the next idle; otherwise treat it as a failed agent turn - send a `user.message` to let the agent go on, or read each run's result from its `workflow_run.status_ended`. After each run's `workflow_run.status_ended`, the agent takes a turn on the run's ending notice (the notice isn't an event, but the turn's events are; a run ended by the session being archived or terminated gets no notice and no turn - `session.status_terminated` follows instead). The session emits no `session.status_idle` with `stop_reason` `end_turn` until the agent has read the notice, so the work is done at the first such idle with no run open. `requires_action`, `budget_reached`, or `retries_exhausted` idles say nothing about the notice, and an idle your own request causes (an interrupt, for example) doesn't count: if a run ended since the last idle that counted, wait for the next one - after an interrupt, count only an idle that comes after your next `user.message` or `user.define_outcome`; otherwise treat it like any other idle. The agent can start another run in its turn, so check again. With an outcome defined, no evaluation starts while a run is running; the agent's turn on the run's ending notice can start one. A run your interrupt paused is still open, so the work isn't done while it's paused. A run that ends while the session is paused at its budget gets the agent's turn only after you raise or remove the budget.

**A loop that follows runs.** Open the stream, then send the message (`task`: the text of the request). Track each run from `workflow_run.created` to `workflow_run.status_ended`; a `workflow_run.error` is not the end of a run. Answer a custom tool call whose `evaluated_permission` is `allow` when it arrives (for any other value: `shared/managed-agents-tools.md` § Custom Tools); if the server refuses the answer (a 400), log it and go on. The loop below doesn't answer calls that pause for confirmation (`always_ask`, or `auto` with no determination), so a paused call waits indefinitely: add a branch that answers each `agent.tool_use`, `agent.mcp_tool_use` or `agent.custom_tool_use` whose `evaluated_permission` is `ask` (§ Tool permissions and custom tools from subagent threads shows the answer; deny when unattended), and never one that allows every call, which would turn `always_ask` into always allow. Stop at an idle with `end_turn` when no run is open, or when the session terminates. The loop keeps waiting at every other idle, so handle `budget_reached` and `retries_exhausted` in your own code (see "When the work is done").

```python
open_runs: set[str] = set()
with client.beta.sessions.events.stream(session.id) as stream:
    client.beta.sessions.events.send(
        session.id,
        events=[{"type": "user.message", "content": [{"type": "text", "text": task}]}],
    )
    for event in stream:
        match event.type:
            case "workflow_run.created":
                open_runs.add(event.workflow_run_id)
            case "workflow_run.status_ended":
                open_runs.discard(event.workflow_run_id)
                print(f"Run {event.workflow_run_id} ended: {event.result.type}")
            case "agent.custom_tool_use" if event.evaluated_permission == "allow":
                # you write call_tool(): run the tool and return its result as text
                result = call_tool(event.name, event.input)
                try:
                    client.beta.sessions.events.send(
                        session.id,
                        events=[{
                            "type": "user.custom_tool_result",
                            "custom_tool_use_id": event.id,
                            "content": [{"type": "text", "text": result}],
                        }],
                    )
                except anthropic.BadRequestError as error:
                    # The server can refuse an answer that comes after it archived the call's thread.
                    print(f"Answer to {event.name} refused: {error.message}")
            case "session.status_idle":
                if not open_runs and event.stop_reason.type == "end_turn":
                    break
                # Any other idle: still waiting. Handle budget_reached and retries_exhausted here.
            case "session.status_terminated":
                break
```

```typescript
const openRuns = new Set<string>();
const stream = await client.beta.sessions.events.stream(session.id);
await client.beta.sessions.events.send(session.id, {
  events: [{ type: "user.message", content: [{ type: "text", text: task }] }],
});
loop: for await (const event of stream) {
  switch (event.type) {
    case "workflow_run.created":
      openRuns.add(event.workflow_run_id);
      break;
    case "workflow_run.status_ended":
      openRuns.delete(event.workflow_run_id);
      console.log(`Run ${event.workflow_run_id} ended: ${event.result.type}`);
      break;
    case "agent.custom_tool_use": {
      if (event.evaluated_permission !== "allow") break;
      // you write callTool(): run the tool and return its result as text
      const result = await callTool(event.name, event.input);
      try {
        await client.beta.sessions.events.send(session.id, {
          events: [{
            type: "user.custom_tool_result",
            custom_tool_use_id: event.id,
            content: [{ type: "text", text: result }],
          }],
        });
      } catch (error) {
        if (!(error instanceof Anthropic.BadRequestError)) throw error;
        // The server can refuse an answer that comes after it archived the call's thread.
        console.log(`Answer to ${event.name} refused: ${error.message}`);
      }
      break;
    }
    case "session.status_idle":
      if (openRuns.size === 0 && event.stop_reason.type === "end_turn") break loop;
      // Any other idle: still waiting. Handle budget_reached and retries_exhausted here.
      break;
    case "session.status_terminated":
      break loop;
  }
}
```

**Reading the workflow the agent wrote.** The API returns the workflow on no stream or endpoint. What you can read is the names and descriptions of the run and its phases (`workflow_run.created`) and what the workflow gave each of its threads (for an agent the workflow defined, the `system` on the thread's `agent`; and its first input, an `agent.thread_message_received` on that thread's own stream). To read the workflow itself, ask the agent. That is a paid turn in the user's session: tell the user so and get their approval first, unless an approval they have already given covers it. Then, when the work is done (above), send this `user.message` yourself (don't build it into their code unless they ask):

```text
Print the workflow that you started the run with, word for word, in one code block. Do not start another run.
```

The agent writes it out again from its own context, so it is the agent's copy, not a record: say so to the user, and check the phase names in it against that run's `workflow_run.created` (which cuts names to 64 characters). After an `agent.thread_context_compacted` on the primary thread it may no longer have the workflow. Never have the agent run the work again to get it: a new run has a new workflow. If you can't get the workflow (for example: the user declines, no run yet, a run is still open, the session is archived, the agent no longer has it, or the names don't match), say so and work from the events and the threads.

**Read the workflow before you change anything** when you are helping the user improve the quality, cost or speed of a run that has already happened. This holds even when the events' timings seem to show the cause, or the change you have in mind is in the user's own code: timings show when each phase and thread ran, not what the workflow made them wait for. If the user's message gives the exact edit (the line to add, the setting to change), make it, say that you haven't read the workflow, and offer to read it. If not, first read what costs no paid turn: the run's phases (`workflow_run.created`) and, for each of its threads, its first input and, for an agent the workflow defined, its `system` (above). They show how the work was split and what each thread was first told, so don't tell the user the events can't show that. If you can't reach the session's events from here, tell the user that these can be read without a paid turn, and how. Then, before you edit the agent or the user's code, read the workflow that run used. Unless an approval the user has already given covers the paid turn that reading the workflow takes, first tell the user that you haven't read it and ask whether to read it: say that it is a paid turn, and that what the agent prints is its own copy, not a record. Edit nothing until they answer. If the user declines, or you can't get the workflow (the cases above; if a run is still open, wait for it to end first, but don't wait if it is paused, its state is unclear, or it could run for hours), make the change and say in your reply that it is an inference from the run's events and threads, not from its workflow. Offer to read the workflow too, unasked, after the first run that follows a change to the agent's system prompt, when no thread is created while a phase is open, and when results differ from run to run. Otherwise you don't need it: not to follow a run, nor to report its result or cost.

To apply a change to the user's existing agent, update that agent (`agents.update()`): an update that changes the agent makes a new version under the same ID, new sessions that don't pin a version use it, and sessions already created keep the version they started with (`shared/managed-agents-core.md` § Versioning). A version pinned in the user's code has to be changed to the new version too, and an agent listed in another agent's `subagents.predefined_agents` or `workflows.predefined_agents` stays at its listed version until an update to the agent that lists it sends the list again, naming the new version or no version.

In the workflow, look for: a phase that depends on a list that can be empty; how the prompts it writes for its agents define words like "passed" or "confirmed"; values that one phase returns and no later phase uses or checks; and agents meant to judge independently whose prompts don't keep them from each other's files (a run's threads share the session's container and files). If a rule must reach every agent, have the system prompt say "state this to every agent word for word", then search the workflow for the rule's words.

**Interrupting with runs open.** A `user.interrupt` with no `session_thread_id`, or naming the primary thread, stops the agent's turn. It ends no run; no event you send ends a run, and an interrupt that names one of a run's threads stops nothing. The session's runs might pause or keep running, and their events might not show which. A paused run's lifetime might keep passing, so the run can end with `timeout_error`.
- **Waiting tool calls:** after the interrupt, a run thread's tool call might still wait on your client. Answer each one. To cancel a call that asks for confirmation, deny it. To cancel an allowed custom tool call, send a result with `is_error` set to `true` and a text in `content` that says why. While the session is `idle` with `requires_action`, a `user.message` returns 400, so answer the calls first (with async tools, it's usually accepted: `shared/managed-agents-async-tools.md`).
- **To stop the runs,** send a `user.message` asking the agent to stop its runs. A stopped run ends with `result.type: "stopped"`. While the session is `idle` with `budget_reached`, a `user.message` returns 400 until you raise or remove the budget.
- **To continue,** send a `user.message` asking the agent to continue its runs. After an interrupt, the runs might wait for this message. If the session is `idle` with `budget_reached`, raise or remove the budget first.
- **Run results:** a run that ends after the interrupt still sends `workflow_run.status_ended`. The agent's turn on its ending notice might not come: send a `user.message`, or read `result` yourself.

**While a run is open:**
- **Session status:** a run that is running keeps the session `running`, even while none of its threads is working, and no `session.status_idle` arrives except one with `requires_action` (no thread working, one waiting on your client); after a run ends it usually stays `running` through the agent's turn on the notice (a `requires_action` or `retries_exhausted` idle can come first, and an interrupt or the budget can hold the notice). An idle run doesn't keep the session `running`, so with every open run idle the session can report `idle` - at the budget (`budget_reached`) or after an interrupt.
- **Archive and delete** might end the work of a run that is still open. While a run is open, the server might refuse either with a 400 (its `error.details.error_code` can be `"workflow_run_open"`), whatever status the session reports, or might accept it and end the run. So don't send either while you still want a run's work. To archive or delete, first ask the agent to stop its runs, or wait for each run's `workflow_run.status_ended` (a paused run might not end by itself - § Interrupting with runs open); then send the request when the session is `idle`. An archive that is accepted ends each run still open with `result.type: "stopped"`; after an archive, a run's `workflow_run.status_ended`, and the `phase_ended` of a phase still open, don't arrive on the stream: list the session's events to read them. After a delete that is accepted, no `workflow_run` event reports the end of the session's runs.
- **Updating the session's `agent`** (`sessions.update()`) returns 400 with `workflow_run_open` while any run is open, paused or not; an interrupt doesn't clear this (it ends no run), so ask the agent to stop its runs, or wait for every run's `workflow_run.status_ended` (a paused run might not end by itself).
- **Tool calls from a run's threads** (a custom tool, a tool confirmation, or a sandbox tool on a self-hosted sandbox) appear on the primary thread's stream. Answer with the `tool_use_id` or `custom_tool_use_id` alone. The event's `session_thread_id` names the run's thread. While the run's other threads are working, the session stays `running` and sends no `session.status_idle`, so don't wait for a `requires_action` idle: act on the tool-use event itself (`agent.tool_use`, `agent.mcp_tool_use`, or `agent.custom_tool_use`) as it arrives. When the run finishes with a thread or ends, a call from that thread that still waits on you is void: the server writes no result for it and can refuse a later tool result with a 400. A tool confirmation that comes too late returns 200, which doesn't mean that the tool ran. After an interrupt the call might still wait on you (§ Interrupting with runs open).
- **Budget:** a run's model requests count toward the session's usage and budget; run events carry no usage figures, but each of the run's threads reports its own `usage`. At the budget every open run pauses and stays open, and each one not already idle gets a `workflow_run.status_idle` (a run that an in-flight model request starts during the pause might get `workflow_run.status_idle` as its first status event, with no `status_running` before it; a run can pause and resume more than once, its `status_running` and `workflow_run.status_idle` events alternating). Raise or remove the budget to resume the runs the budget paused (don't count on that resuming a run your interrupt paused; for those, send a `user.message` asking the agent to resume); each then gets a `workflow_run.status_running`, even one that had no thread at work, and the session reports `running` again unless a call waits on your client. If the session reports `budget_reached` and nothing paused at the budget is still waiting (no run or thread, and no unread ending notice; a notice your interrupt holds doesn't count), the update starts nothing: the session sends a new `session.status_idle` without `budget_reached`. `workflow_run.status_idle` doesn't say why the run is idle (the budget, or your interrupt): to tell whether the budget paused it, check the session's `stop_reason` for `budget_reached`; while it reports `requires_action` instead, look for a `session.thread_status_idle` with `stop_reason` `budget_reached` from one of the session's threads, or compare the session's `usage.list_cost` with its budget. A run that ends while paused gets `status_ended` with no `status_running` before it, so treat its end as the end of the pause too. An interrupt during the pause ends no run - the runs are already paused, so no second `workflow_run.status_idle` follows. A pause might not stop a run's lifetime from passing, so a run that stays paused can end with `timeout_error`.

**Limits** (server-set, not configurable): 64 threads working at once in one run today (the run creates no more until one finishes; the API doesn't promise this number); 1,000 threads over a run's life (a run that goes over the server's limit ends with `result.error.type: "thread_limit_error"`; the number of a run's threads might still pass 1,000, so don't treat 1,000 as a hard ceiling); a run lifetime of 24 hours by default, which a pause might not stop from passing (the agent can give a run a shorter lifetime; your code can't set it; a run that outlives it ends with `result.error.type: "timeout_error"`); 10 runs open at once per session by default, counting idle runs (a start at the limit is refused: the agent's tool call gets an error, no run is created, and a `workflow_run.error` with `workflow_run_id: null` and `error.type: "max_workflow_runs_error"` reports it; no limit on runs over a session's life). Run and phase names are cut to 64 characters and descriptions to 256. The server also limits workflows in other ways. A workflow the server refuses at the start gets a `workflow_run.error` and no run. After the start, going over one of these other limits ends the run with `result.error.type: "unknown_error"`, and a workflow found to break a rule for workflows that is not a limit ends it with `result.error.type: "program_error"`, each after a `workflow_run.error`.

---

## Threads

The session-level event stream is the **primary thread** - it shows the coordinator's trace plus a condensed view of subagent activity (thread status transitions and cross-thread messages, not every subagent tool call). Drill into a specific subagent via the per-thread endpoints:

| Operation | HTTP | SDK (`client.beta.sessions.threads.*`) |
|---|---|---|
| List threads | `GET /v1/sessions/{sid}/threads` | `.list(session_id)` |
| Retrieve one | `GET /v1/sessions/{sid}/threads/{tid}` | `.retrieve(thread_id, session_id=...)` |
| Archive | `POST /v1/sessions/{sid}/threads/{tid}/archive` | `.archive(thread_id, session_id=...)` |
| List thread events | `GET /v1/sessions/{sid}/threads/{tid}/events` | `.events.list(thread_id, session_id=...)` |
| Stream thread events | `GET /v1/sessions/{sid}/threads/{tid}/stream` | `.events.stream(thread_id, session_id=...)` |

Each `SessionThread` carries `id`, `status` (`running` | `idle` | `rescheduling` | `terminated`), `agent` (a resolved snapshot of the agent config - `id`, `name`, `model`, `system`, `tools`, `skills`, `mcp_servers`, `version` - except advisor threads, whose `agent` is the two-field advisor form `{"type": "advisor", "model": ...}` - see § Advisor - and the threads of agents that a workflow or the coordinator defines, whose `agent` has the `inline` form: the session agent's config without `id`, `version`, or `multiagent`, and with its own `name`, `description`, and `system`), `parent_thread_id` (null for the primary thread, which is included in the list), `workflow_run_id` (null except on a workflow run's threads - see § Dynamic workflows), `archived_at`, and optional `stats`/`usage`. Per-thread `usage.list_cost` figures do **not** sum to the session total - the session figure additionally includes session running time and each figure is rounded independently; the session-level `usage.list_cost` is authoritative. **Session status aggregates thread statuses** - if any thread is `running`, `session.status` is `running`. Max **25 child threads** per session, idle ones included until archived (advisor threads are exempt - see § Advisor - and so are a workflow run's threads - see § Dynamic workflows). When draining a per-thread stream, break on `session.thread_status_idle` (and check its `stop_reason` as you would for the session-level idle).

**A session budget is one shared cap across all threads** - no per-thread caps. Each thread's consumption is priced at its own served model, and threads pause independently (`stop_reason: budget_reached`) as the shared cap is reached; one thread can pause while another finishes its in-flight request. A thread waiting on `requires_action` outranks the cap at the session level. See `shared/managed-agents-core.md` § Session budgets.

---

## Multiagent events (on the session stream)

| Event | Payload highlights | Meaning |
|---|---|---|
| `session.thread_created` | `session_thread_id`, `agent_name` | A new thread was created. Carries `workflow_run_id`: the run's id for a workflow run's thread, `null` otherwise (§ Dynamic workflows). |
| `session.thread_status_running` | `session_thread_id`, `agent_name` | Thread started activity. |
| `session.thread_status_idle` | `session_thread_id`, `agent_name`, **`stop_reason`** | Thread is awaiting input - or paused at the session's shared budget (`stop_reason: budget_reached`). Inspect `stop_reason` (same shape as `session.status_idle.stop_reason`). |
| `session.thread_status_rescheduled` | `session_thread_id`, `agent_name` | Thread is rescheduling after a retryable error. |
| `session.thread_status_terminated` | `session_thread_id`, `agent_name` | Thread terminated, for example because it was archived or hit an unrecoverable error, or because it was an advisor consultation thread whose consultation ended (see § Advisor). |
| `agent.thread_message_sent` | `to_session_thread_id`, `to_agent_name`, `content` | *This* thread sent a message to another thread. On the primary stream: the coordinator sent a task or follow-up to an agent. |
| `agent.thread_message_received` | `from_session_thread_id`, `from_agent_name`, `content` | A message arrived on *this* thread from another. On the primary stream: an agent sent a report or question to the coordinator. |

> **Direction is relative to the thread whose stream carries the event**, not to the coordinator. The same delegated task is an `agent.thread_message_sent` on the primary stream and an `agent.thread_message_received` on the child's own stream. Reading `_received` as "a subagent finished" is wrong once you're reading a child stream.

---

## Previewing a subagent's text

Each thread's stream accepts the same `event_deltas[]` parameter as the session-level stream, so you can watch a subagent's text as the model generates it:

```
GET /v1/sessions/{sid}/threads/{tid}/stream?event_deltas%5B%5D=agent.message
```

**Previews are thread-scoped.** A child's previews are delivered only on that child's stream and never cross-posted to the session-level stream, whose previews stay scoped to the primary thread. So watching a subagent live means opening its thread stream - the session stream will not show it, no matter what you pass.

> Warning: **Only plain assistant text previews.** A subagent's *reply to its coordinator* rides `agent.thread_message_sent` and is never previewed. A worker that does nothing but report back therefore streams no deltas at all, even with a correct opt-in on the right thread. To get a live preview out of a subagent, its prompt has to make it write the answer as a plain assistant message in its own thread first, and only then report to the coordinator. Run one accumulator per connection, and exit the read loop on `session.thread_status_idle`. Opt-in, accumulate, and reconcile details: `shared/managed-agents-events.md` -> Live previews.

---

## Advisor

The `advisor` member of the `multiagent` block, `{"type": "enabled", "model": "<model id>"}`, gives the session's **primary thread** an advisor: a model it can consult mid-turn for strategic guidance (planning an approach, getting unstuck, reviewing work before finishing). It has exactly two fields - `type` and `model` - and works with or without a roster; it is never an entry in `subagents.predefined_agents` or `workflows.predefined_agents`. The advisor is also available as a server tool on the Messages API (`advisor_20260301` - see `shared/tool-use-concepts.md` -> Advisor); the Managed Agents surface differs in configuration and delivery: the member has **no `max_uses`, `max_tokens`, or `caching` fields**, and advice arrives through thread events rather than `advisor_tool_result` blocks.

```python
agent = client.beta.agents.create(
    name="Backend engineer",
    model="claude-sonnet-5-6",
    system="You implement backend features end to end.",
    multiagent={
        "type": "multiagent_20261001",
        "advisor": {"type": "enabled", "model": "claude-opus-5-6"},
        # subagents and workflows are on by default; this agent does the work itself
        "subagents": {"type": "disabled"},
        "workflows": {"type": "disabled"},
    },
)
```

(Claude Opus 5.6 is the default advisor choice. It is a redacted advisor - the agent reads its advice server-side, but the client sees `[{"type": "redacted"}]`; see *Plaintext vs redacted delivery* below. For client-readable advice, a plaintext advisor such as `claude-opus-4-8` is valid only when the agent's own model is `claude-opus-4-8` or below - agents on Claude Opus 5 and later, Claude Sonnet 5.5 and later, Claude Fable 5.2, Claude Mythos 5.2, Claude Fable 5.1, or Claude Mythos 5.1 can only pair with redacted advisors, so client-readable advice is not available for them (pairing table: `shared/tool-use-concepts.md`). An agent on Claude Fable 5.2 or Claude Mythos 5.2 accepts only `claude-fable-5-2` or `claude-mythos-5-2` as its advisor, so set the advisor's `model` to one of them when you move the agent to those models.)

**Rules:**
- **Reserved name.** An enabled advisor reserves the name `anthropic.advisor` - listing an agent literally named `anthropic.advisor` is then a 400.
- **Pairing is validated at agent save:** the advisor model must meet a minimum capability bar, and the agent's own model must not be more capable than its advisor (equals can pair). Invalid pairing -> 400. The valid pairs mirror the Messages advisor tool's executor<->advisor table (`shared/tool-use-concepts.md`).
- **Only the primary thread consults it.** The advisor is not a roster agent: invisible to the coordinator's `list_agents` tool, unreachable via `send_to_agent`, and roster agents cannot consult it.

**How consultations work.** Each consultation runs as a platform-spawned thread named `anthropic.advisor` that terminates itself when done; the advice is delivered to the primary thread as an `agent.thread_message_received` event. Typical event order (the reserved name rides `agent_name` on lifecycle events and `from_agent_name` on the delivery):

1. `session.thread_created`
2. `session.thread_status_running`
3. `agent.thread_message_received` - the advice
4. `session.thread_status_idle` (`stop_reason: end_turn`)
5. `session.thread_status_terminated`

No `agent.tool_use` and no `agent.thread_message_sent` are emitted for a consultation, and **the advice delivery is not guaranteed to precede the advisor thread's idle/terminated events** - don't treat those as "advice already delivered."

**Plaintext vs redacted delivery.** Whether your client can read the advice is the advisor model's policy, mirroring the Messages advisor tool's result variants: models that return plaintext there deliver readable text content here; models that return redacted results deliver `[{"type": "redacted"}]` as the message content on every client surface, while the agent still reads the full advice server-side. Advisor thinking is never surfaced. Clients cannot send `redacted` blocks themselves - an event containing one is a 400.

**Failure and interruption.** A failed consultation - or one abandoned via a `user.interrupt` carrying the advisor thread's `session_thread_id` - never fails the agent's turn: the agent continues after a generic notice. A session-level `user.interrupt` during a consultation halts the whole session as usual (every thread, primary included), terminating the advisor thread with no advice delivered.

**Threads, billing, caching.** Advisor threads are **exempt from the 25-child-thread limit**. They appear in the session's thread list with `agent` set to `{"type": "advisor", "model": ...}` (the model you configured) and `parent_thread_id` set to the primary thread. Consultations are billed at the advisor model's rates; their tokens appear in the advisor thread's usage and the session's totals. Advisor-side prompt caching is automatic - nothing to configure.

**Removing the advisor:** on an agent that already has the `multiagent_20261001` type, update it with `multiagent: {"type": "multiagent_20261001", "advisor": {"type": "disabled"}}`; an update that leaves `advisor` out keeps the advisor. On an agent still on the older `coordinator` type, send its `multiagent` block again, still of that type, without the advisor entry in its `agents` list, or `"multiagent": null` if the advisor was its only entry; to move it to the newer type instead, see § Declare the roster on the coordinator -> Moving off the `coordinator` type. Don't send the `multiagent_20261001` block above to such an agent: a change of type replaces the whole block, so its `agents` list is dropped and `subagents` and `workflows` take their defaults, which are on.

---

## Tool permissions and custom tools from subagent threads

When a subagent needs your client (a tool call that paused for approval - `always_ask`, or `auto` with no determination - or a custom tool result), the request is **cross-posted to the primary thread** with `session_thread_id` identifying the originating thread - so you only need to watch the session stream. Reply with `user.tool_confirmation` (`tool_use_id`) or `user.custom_tool_result` (`custom_tool_use_id`); the server routes by that id, so you do not send `session_thread_id` back. With async tools, answer each call at its own event, not from an idle (`shared/managed-agents-async-tools.md`).

```python
# in the stream loop, for each tool-use event
# confirmed: the set of IDs you have already confirmed in this session
if event.evaluated_permission == "ask" and event.id not in confirmed:
    confirmation = {
        "type": "user.tool_confirmation",
        "tool_use_id": event.id,
        # you write approve(): ask a person or apply your own rule; deny when unattended
        "result": "allow" if approve(event) else "deny",
    }
    client.beta.sessions.events.send(session.id, events=[confirmation])
    confirmed.add(event.id)
```

Send `user.custom_tool_result` the same way, when `shared/managed-agents-tools.md` § Custom Tools says to run the call. A workflow run's threads cross-post their calls too; answer those as each event arrives, without waiting for a `requires_action` idle (§ Dynamic workflows -> While a run is open).

**`auto` in multiagent sessions.** Only what you send on the primary thread counts as your intent under `auto`: the text of your `user.message` events and the description in a `user.define_outcome` event. Nothing in a subagent's thread does (your client posts no messages there, and the coordinator's messages to the subagent don't count). The server can still read other text in the session, and it can influence a decision, even toward allowing a call. A call the server denies under `auto` is **not** cross-posted - its event and the error tool result appear only on the subagent's own thread stream, and the subagent keeps running.

---

## Interrupting and archiving threads

- **`user.interrupt` without `session_thread_id` interrupts every non-archived thread in the session, including the primary** - it is not a primary-only stop (with dynamic workflows on, § Dynamic workflows -> Interrupting with runs open says what it does to open runs and their threads; an interrupt naming the primary thread does the same). Pass `session_thread_id` to target one thread.
- **Against a child thread blocked on `requires_action`** (for a workflow run's thread, see § Dynamic workflows -> Interrupting with runs open), the interrupt closes each pending tool call with an *error* tool result (`"Tool execution was interrupted before completion. Please retry."`) and re-emits `session.thread_status_idle` with `stop_reason: end_turn` directly - the model is not sampled. Against a thread idle with `end_turn` or `budget_reached`, the interrupt is a no-op; naming a terminated thread is a 400. One more exception: a session on a self-hosted environment whose worker failed the claimed work item (e.g. a memory-store mount error) sits `idle`, and a `user.interrupt` re-queues that work so the next worker claim retries (`shared/managed-agents-self-hosted-sandboxes.md` § Memory stores -> Troubleshooting).
- **Archive requires the thread to be idle, and `requires_action` counts as idle** - a thread parked on a pending tool call can be archived directly. Only a *running* thread must be interrupted first. A workflow run's thread is the exception: it can't be archived while its run is open.

---

## Pitfalls

- **Don't put the roster on `sessions.create()` or in `tools[]`.** `multiagent` is a top-level agent field; update the coordinator, then start a session that references it.
- **Don't assume shared context.** Threads share the filesystem but not conversation history or tools. If the coordinator needs a subagent to act on something, it must say so in the delegated message (or write it to disk).
- **Depth > 1 is a validation error.** Rostering an agent that itself has `multiagent` set (either type, even with workflows disabled) fails the create or update - only the session's coordinator delegates.
- **Know what is on by default.** On the `multiagent_20261001` type, `workflows` is enabled by default: when you create the agent or switch it to this type without `workflows` or with `workflows: null`, and when an update sends `workflows: null`. Write it out anyway. When the user has said not to use workflows or asked to keep the agent's cost down, set `workflows: {"type": "disabled"}`; later updates that leave `workflows` out keep it off. `subagents` is enabled by default too, with its `inline_agents` enabled, so the agent can delegate to agents it defines itself; to keep a roster and stop that, set `subagents.inline_agents` to `{"type": "disabled"}` (`subagents: {"type": "disabled"}` turns the roster off as well), and, when workflows are on, do the same under `workflows`, listing the workers in `workflows.predefined_agents` (§ Declare the roster on the coordinator).
- **Don't turn on dynamic workflows without a system-prompt line saying when to start a run, and don't make that line unconditional.** The setting gives the agent the ability; the line tells it when to use it. Keep runs to the tasks that need them, because every agent in a run uses tokens. Leave workflows off for simple agents.

For per-language bindings beyond Python, fetch `https://platform.claude.com/docs/en/managed-agents/multiagent-orchestration.md` (see `shared/live-sources.md`).
