# Managed Agents - Onboarding Flow

> **Invoked via `/claude-api managed-agents-onboard`?** You're in the right place. Run the interview below - don't summarize it back to the user, ask the questions. **If a URL follows the subcommand** (`/claude-api managed-agents-onboard https://...`), the page it names replaces the interview: read `shared/managed-agents-onboarding-from-url.md` and follow that instead. **If a quickstart name follows** (`/claude-api managed-agents-onboard deep-researcher`; the names are the file stems in `shared/managed-agents-quickstarts/`), read `shared/managed-agents-onboarding-from-quickstart.md`. And once the user has described the job: if one of those templates fits, offer it once before going on.

Claude Managed Agents is a hosted agent: Anthropic runs the agent loop and provisions a sandboxed container per session where the agent's tools execute (or your own worker, with a `self_hosted` environment - see `shared/managed-agents-self-hosted-sandboxes.md`). You supply an **agent config** (tools, skills, model, system prompt - reusable, versioned) and an **environment config** (the sandbox - reusable across agents). Each run is a **session**.

The flow is four beats - **describe -> agent -> environment -> session** - the same arc as the Console quickstart, and the same philosophy: **value before credentials**. The user goes from idea to a runnable session before any auth ask; each credential is *flagged* at the moment the design makes it relevant (§2) and *collected* once, at session setup (§4), where it binds (`sessions.create()`) and gets exercised (smoke-test). Read `shared/managed-agents-core.md` alongside this - it has full detail for each knob; this doc is the interview script.

---

## 1. Describe the task

**Open with a one-breath signpost and a single open prompt - don't guess, don't questionnaire.** In your own words:

> Managed Agents is hosted - Anthropic runs the agent loop, the sandbox, and the infrastructure; you just define the agent. We'll do this in three moves: the agent, the environment it runs in, then a live test session. So: describe the agent you want - what should it do, and what kicks it off (a person, an event, a schedule)?

Let them answer in full before configuring anything.

## 2. Configure the agent - propose, don't interrogate

Their description does the interview's work. Draft the agent config from it and **present it as a proposal with your suggestions inline** - the user reacts to a concrete config instead of answering a question list. At most one batched follow-up for true gaps. Suggest where the description gives you an opening:

- **Tools** - enable the prebuilt toolset (`agent_toolset_20260401`: `bash`, `read`, `write`, `edit`, `glob`, `grep`, `web_fetch`, `web_search`) with both web tools off: `configs: [{name: web_fetch, enabled: false}, {name: web_search, enabled: false}]`. Always list both explicitly rather than relying on the API default: a bare `{type: agent_toolset_20260401}` enables all eight, and of the environment's `networking` choices (§3) only `limited` restricts the web tools, to the hosts in `allowed_hosts`. Set a web tool to `enabled: true` only when the description names something that needs it (`web_search` to find pages, `web_fetch` to read a URL); an open-ended or general-purpose job is not a reason - leave both off and tell the user how to switch them on. When you do enable one, say so in the proposal, and when the sites are known in advance, add them to the tool's `allowed_domains` (`shared/managed-agents-tools.md` § Web search & web fetch settings) and, under `limited` networking, to the environment's `allowed_hosts` (§3), which also opens them to the sandbox. Set the toolset's `default_config` to `permission_policy: {type: auto}`: the server runs the calls it judges safe, denies high-risk ones, and pauses a call it cannot judge. Put `always_ask` on any tool a person must review first, and leave `mcp_toolset` at its default (`always_ask`). **Suggest MCP servers** for any third-party service the job names (GitHub, Linear, Slack, ...) - and flag the credential each one implies as you suggest it ("Linear MCP -> you'll need a Linear API token at kickoff"), so §4's auth step is a formality, not a surprise. Collection itself waits for §4. Custom tools only if the user's own app must answer calls (name, description, input schema - their handler code is theirs; don't generate it).
- **Skills** - **suggest** prebuilt `xlsx`/`docx`/`pptx`/`pdf` when the job produces those artifacts; custom by `skill_id` (up to 500 per session, prebuilt + custom combined).
- **Outcome - the default kickoff when the job is one deliverable.** If the job produces one checkable thing (an artifact, a report, a PR, a dataset), draft a starter rubric from the description - explicit, independently gradeable criteria: not "a good report" but "a CSV with a numeric `price` column per SKU" - and propose it inline with the config; the harness grades and iterates against it (`shared/managed-agents-outcomes.md`). The user not having a rubric is not a reason to skip this - drafting one is your job; mark it as a starter to tune. Use a conversational kickoff when the job is interactive (a chat surface, human-in-the-loop steering) or answers a stream of questions or requests - no outcome per answer.
- **On-hand resources** - repos on disk (`github_repository`: URL, optional `mount_path`/`checkout`; token comes in §4), files to seed (Files API upload -> `{type: "file", file_id, mount_path}`; read-only), if the job references them.
- **Model** - default `claude-opus-5-6`; `claude-fable-5-2` for the hardest long-horizon work (`shared/model-migration.md` -> Migrating to Claude Fable 5.2).
- **Dynamic workflows - for any job that uses more than one agent.** If the job splits across agents or has many pieces (reviewing hundreds of documents, cross-checking many sources, repeating the same step across many items), add dynamic workflows to the config you propose: `multiagent: {type: "multiagent_20261001", workflows: {type: "enabled"}}` and the line in the system prompt saying which kinds of tasks call for a workflow run (`shared/managed-agents-multiagent.md` § Dynamic workflows). Say that they are on, what they do for this job, and that every agent in a run uses tokens, so the session needs a budget. Leave them off for simple jobs, and when the user has said not to use them or asked to keep the agent's cost down.
- **Async tools - turn them on.** Say in the proposal that the agent keeps working and answers messages while its tool calls run, that an approval holds only its own call, that they can add cost, and how to turn them off (`shared/managed-agents-async-tools.md`; SKILL.md lists when to leave them off).

> Important: **PR creation needs the GitHub MCP server too** - a `github_repository` mount is filesystem-only. Edit in the mount -> push branch via `bash` -> open the PR via the MCP `create_pull_request` tool.

Full detail per knob: `shared/managed-agents-tools.md` (toolset, MCP, custom tools, skills), `shared/managed-agents-environments.md` (repos, files).

## 3. Environment

Usually zero or one question:

- **Reuse or create?** Environments are shared across agents - check for an existing one first.
- **Networking** - always set it explicitly rather than relying on the API default. Prefer `limited` and allow only what the job needs: `allow_package_managers: true` if it installs packages, and `allow_mcp_servers: true` (or every MCP server domain in `allowed_hosts`) if the agent declares MCP servers - otherwise session creation fails with a 400 naming the blocked hosts. If `web_search` or `web_fetch` is enabled, list the sites it must reach in `allowed_hosts`: when `allowed_hosts` lists no hosts, those tools return no page or search result. Use `unrestricted` only when the agent must reach hosts you can't list in advance.
- **Suggest `self_hosted`** when the signals are there: tools must run on their own infra, secrets can't leave it, or they need binaries/data the cloud container won't have (`shared/managed-agents-self-hosted-sandboxes.md`; on Claude Platform on AWS the worker authenticates with IAM instead of an environment key and sessions there can't attach memory stores). Otherwise `cloud` - don't raise it unprompted for simple jobs.

## 4. Session - auth, then test run

**Auth happens here - collect the credentials flagged in §2, now that the config is settled:** a vault (existing or `vaults.create()`) + `vaults.credentials.create()` for each MCP server declared in §2, `environment_variable` credentials for API keys the job uses (substituted at egress; the sandbox sees a placeholder), and the `authorization_token` for each repo mount. Credentials are write-only; MCP credentials match servers by URL and auto-refresh. See `shared/managed-agents-tools.md` -> Vaults.

**Silent viability gate - run this yourself before emitting anything; surface only the gaps.** Walk the job clause by clause: every verb maps to an enabled tool or MCP server ("open a PR" -> GitHub MCP, not just the mount; "look it up online" -> `web_search` / `web_fetch` set to `enabled: true`); every MCP server and repo mount has its credential from the auth step; every external host is reachable under the networking choice; every file/repo/dataset the job references is mounted; "done" is checkable. If something's missing, say so and resolve it - don't emit a config you already know is under-resourced.

**Kickoff - pick one, never both. Outcome is the default:**
- `user.define_outcome` + rubric - the default when the job is one deliverable (§2 drafts the rubric); the harness iterates and grades until the rubric passes.
- `user.message` - for conversational sessions, agents that answer a stream of questions or requests, and runs that change records in outside systems (tickets) rather than producing an artifact.
- **Scheduled shape?** Skip per-session kickoff entirely - create a **deployment** (`deployments.create()` with `schedule` + `initial_events`); each firing creates the session autonomously. See `shared/managed-agents-scheduled-deployments.md`.

Mechanics to bake into the runtime code: session creation resolves resources (a bad mount surfaces there, before tokens) but does not itself provision the sandbox; open the event stream *before* sending the kickoff; break on `session.status_terminated`, or `session.status_idle` with any non-`requires_action` `stop_reason` - terminal, or `budget_reached`, which is not terminal (only a budget change/removal resumes it) (`shared/managed-agents-client-patterns.md` Pattern 5); answer every tool-use event whose `evaluated_permission` is `ask` with `user.tool_confirmation` (Pattern 4) when its event arrives - a paused call waits indefinitely, and without async tools it blocks new messages; handle each `agent.custom_tool_use` as `shared/managed-agents-tools.md` § Custom Tools says; usage lands on `span.model_request_end`; artifacts land in `/mnt/session/outputs/` (`files.list({scope_id: session.id, ...})`).

## 5. Integrate - emit the code

Go straight from the last answer to the code - no preamble, no lecture about setup-vs-runtime; the two-block structure shows it. Generate **two clearly-separated blocks**:

**Block 1 - Setup (files + `ant apply`; the IDs land in `claude-lock.json`).** Agents and environments are version-controlled definitions - write them as files and sync them with `ant apply` (`shared/anthropic-cli.md` -> Version-controlled Managed Agents resources):

1. `agents/<name>.md` - YAML frontmatter (`name`, `model`, `tools`, `mcp_servers`, `skills`) with the system prompt as the Markdown body - and `environments/<name>.yaml`. Reusing an existing environment (§3)? Write no environment file (it would create a second one), leave it out of the commands below, and use the existing `env_...` ID wherever an environment is named (Block 2, a deployment file's `environment_id`).
2. ```sh
   ant apply --dry-run -v agents/<name>.md environments/<name>.yaml   # prints the full plan, every field; changes nothing
   ant apply agents/<name>.md environments/<name>.yaml                # asks, then creates; run it again after any edit to update
   ```
   Name the files you just wrote - never `.` or a directory, which is walked and also creates whatever else in the repo looks like a resource (a Claude Code plugin's `agents/*.md` and `skills/*/SKILL.md`, files the user never read). Without a terminal (a coding agent's shell) the second command prints the plan and exits; it applies only with `--yes`, which is the user's approval, not yours: show them the dry-run plan and add it only once they say go ahead. If the plan would create or change anything you did not write, or a file you did not write sits at a path you need, stop and ask; never add `--force` or `--prune` on your own.
3. Keep `claude-lock.json` beside the files (commit both if this is a repo) - it holds the IDs, and without it the next `ant apply` creates duplicates. Copy the IDs Block 2 needs (agent, environment; scheduled shape: the deployment) into the app's own config or env vars once - `resources["./agents/<name>.md"].id` and so on, keyed by the path the plan printed - so the running app does not depend on the lockfile.

If `ant` is missing or older than 2.18.0 (`ant --version`), say so and offer to install or upgrade it (`shared/anthropic-cli.md` -> Install and auth). On Claude Platform on AWS the user sets `AWS_REGION` and `ANTHROPIC_AWS_WORKSPACE_ID` in place of `ant auth login` (same section). On Claude Models on Google Cloud (Anthropic managed) use the latest `ant` and follow `shared/google-cloud-anthropic-managed.md` -> `ant` CLI in place of `ant auth login`. Ask before running an installer, and do not silently fall back to the SDK; use the SDK fallback below only if the user declines or it cannot be installed.

SDK fallback if the user asks (on either platform above, with its client from `shared/claude-platform-on-aws.md` or `shared/google-cloud-anthropic-managed.md`): label it `# ONE-TIME SETUP - run once, save the IDs` and call `environments.create()` -> `agents.create()`.

> Warning: **Deployments are newer than the rest of the MA surface.** Before emitting `ant beta:deployments ...` or `client.beta.deployments` / `client.beta.deployment_runs` calls, verify the user's installed CLI/SDK exposes them (`ant beta:deployments --help`; `hasattr(client.beta, "deployments")`). If not, emit raw HTTP against `POST /v1/deployments` with the `managed-agents-2026-04-01` beta header, and leave an upgrade note marking what simplifies to SDK calls.

**Scheduled shape? The deployment is setup, not runtime.** Create it in Block 1. With `ant apply`: write `deployments/<name>.md` and add it to the same `ant apply` command. It names the agent and environment by path (a reused environment by its `env_...` ID); the frontmatter is `schedule`, `async_tools` and the rest of the create body, and the Markdown body becomes a `user.message` kickoff (for an Outcome kickoff put `initial_events` in the frontmatter and leave the body empty, not both). With the SDK: `deployments.create()` with `schedule` + `initial_events` + `async_tools` after the agent/environment IDs exist. Block 2 is then **not** a session loop - there is no per-run kickoff to send. Emit instead: a manual-run trigger (`POST /v1/deployments/{id}/run`) so the user can test now rather than wait for the first firing - the manual run doubles as the smoke test - plus a fetch helper (latest `deployment_runs` entry -> `session_id` -> Console URL + `files.list(scope_id=session_id)` for the artifacts). Nobody streams a scheduled session, so a paused call (`evaluated_permission: ask`) would wait indefinitely: also emit a `session.status_idled` webhook handler (`shared/managed-agents-webhooks.md`; the user registers its URL in Console) that lists the session's events and answers each paused call with `user.tool_confirmation` - deny unless the user gives a rule. With async tools that webhook might not come, so also list the events of `running` sessions on a timer and answer each call once.

**Block 2 - Runtime (every invocation; conversational and Outcome shapes).** SDK code in the detected language (Python/TS/cURL - SKILL.md -> Language Detection); don't emit shell loops here:

1. Load `agent_id` + `env_id` from config/env (where Block 1 put them)
2. `sessions.create(agent=AGENT_ID, environment_id=ENV_ID, async_tools={"type": "enabled"}, resources=[...], vault_ids=[...])`, then print the Console URL so the user can watch live: `https://platform.claude.com/workspaces/default/agents/sessions/{session.id}` (swap `default` for their workspace slug)
3. **Smoke-test when the job depends on MCP servers, credentials, or locked-down hosts** - `sessions.create()` returns a 400 when `limited` networking blocks one of the agent's MCP server hosts, but a wrong credential, or a blocked host the agent only reaches from the sandbox at run time, does not show up there, only on first use. One cheap probe turn ("Confirm you can reach <service> and list 1-2 items; don't start the task"), verify, then send the real kickoff. Skip when there are no external dependencies.
4. Open stream -> send the §4 kickoff -> loop with the terminal gate from §4.

> Warning: **Never emit `agents.create()` and `sessions.create()` in the same unguarded block** - that teaches creating a new agent per run, the #1 anti-pattern. Single-script requests: wrap creation in `if not os.getenv("AGENT_ID"):`.

Pull exact syntax from `{lang}/managed-agents/README.md` for your detected language (cURL: use `curl/managed-agents.md` as the wire-level reference). Don't invent field names.
