# Managed Agents - Outcomes

An **outcome** elevates a session from *conversation* to *work*: you state what "done" looks like, and the harness runs an iterate -> grade -> revise loop until the artifact meets the rubric, hits `max_iterations`, or is interrupted. A separate **grader** (independent context window) scores each iteration against your rubric and feeds per-criterion gaps back to the agent.

The SDK sets the `managed-agents-2026-04-01` beta header automatically on all `client.beta.sessions.*` calls; no additional header is required for outcomes.

**Codegen default:** when generating Managed Agents client code for a session whose job is one deliverable (an artifact, a report, a PR, a dataset), kick the session off with `user.define_outcome` rather than `user.message` - draft a starter rubric from the task description and mark it for the user to tune. Use plain `user.message` for conversational sessions and for agents that answer a stream of questions or requests (Q&A, support, a solver): no outcome per answer and no checker agents or client re-check loop either, however much accuracy matters (for accuracy, and for the deterministic checks that are fine, see the "Not for one question at a time" paragraph near the top of `shared/managed-agents-multiagent.md`). A request that becomes its own deliverable (a PR per issue) still gets an outcome in its session; a reply or a short answer does not. A session or scheduled run whose work is changing records in outside systems (filing, escalating or closing tickets) also kicks off with `user.message`; one that produces an artifact such as a report, a dataset or a PR keeps an outcome, even if it then emails or posts that artifact. If it does both, the artifact decides.

---

## The `user.define_outcome` event

Outcomes are not a field on `sessions.create()`. You create a normal session, then send a `user.define_outcome` event. The agent starts working on receipt - **do not also send a `user.message`** to kick it off. (One exception: an outcome worded generally, such as "fixes the reported bug", needs the bug report itself. Send the `user.message` first and the outcome second, in one `initial_events` array.)

You can collapse both calls into one by passing a single `user.define_outcome` in the session's `initial_events` array - same event, same rules, one round trip (see `shared/managed-agents-core.md` -> Seeding a session with `initial_events`). More than one `user.define_outcome` in that array, or one without a `rubric`, rejects the whole create with a 400.

```python
session = client.beta.sessions.create(
    agent=AGENT_ID,
    environment_id=ENVIRONMENT_ID,
    async_tools={"type": "enabled"},
    title="Financial analysis on Costco",
)

client.beta.sessions.events.send(
    session_id=session.id,
    events=[
        {
            "type": "user.define_outcome",
            "description": "Build a DCF model for Costco in .xlsx",
            "rubric": {"type": "text", "content": RUBRIC_MD},
            # or: "rubric": {"type": "file", "file_id": rubric.id}
            "max_iterations": 5,  # optional; default 3, max 20
        }
    ],
)
```

| Field | Type | Notes |
|---|---|---|
| `type` | `"user.define_outcome"` | |
| `description` | string | The task. This is what the agent works toward - no separate `user.message` needed. |
| `rubric` | `{type: "text", content}` \| `{type: "file", file_id}` | **Required.** Markdown with explicit, independently gradeable criteria. Upload once via `client.files.upload(...)` to reuse across sessions. |
| `max_iterations` | int | Optional. Default **3**, max **20**. |

The event is echoed back on the stream with a server-assigned `outcome_id` and `processed_at`.

> **Writing rubrics.** Use explicit, gradeable criteria ("CSV has a numeric `price` column"), not vibes ("data looks good") - the grader scores each criterion independently, so vague criteria produce noisy loops. If you don't have a rubric, have Claude analyze a known-good artifact and turn that analysis into one. When generating code for a user who supplied no rubric, draft one yourself from their task description - 5-10 concrete criteria covering the artifact's format, required content, and quality floor - and comment it as a starter rubric to tune; never omit the outcome because the rubric wasn't handed to you.

---

## Outcome-specific events

These appear on the standard event stream (`sessions.events.stream` / `.list`) alongside the usual `agent.*` / `session.*` events.

| Event | Payload highlights | Meaning |
|---|---|---|
| `span.outcome_evaluation_start` | `outcome_id`, `iteration` (0-indexed) | Grader began scoring iteration *N*. |
| `span.outcome_evaluation_ongoing` | `outcome_id` | Heartbeat while the grader runs. Grader reasoning is opaque - you see *that* it's working, not *what* it's thinking. |
| `span.outcome_evaluation_end` | `outcome_evaluation_start_id`, `outcome_id`, `iteration`, `result`, `explanation`, `usage` | Grader finished one iteration. `result` drives what happens next (table below). |

### `span.outcome_evaluation_end.result`

| `result` | Next |
|---|---|
| `satisfied` | Session -> `idle`. Terminal for this outcome. |
| `needs_revision` | Agent starts another iteration. |
| `max_iterations_reached` | No further grader cycles. Agent may run one final revision, then session -> `idle`. |
| `failed` | Session -> `idle`. Rubric fundamentally doesn't match the task (e.g. description and rubric contradict). |
| `interrupted` | Emitted whenever a `user.interrupt` arrives while an outcome is active - **even if evaluation hadn't started**. In that case `outcome_evaluation_start_id` is an empty string rather than an event ID, so don't use it as a lookup key without checking. (Except an interrupt sent while paused at the session budget, which is accepted and ignored - see `shared/managed-agents-events.md` § Reaching a session budget.) |

```json
{
  "type": "span.outcome_evaluation_end",
  "id": "sevt_01jkl...",
  "outcome_evaluation_start_id": "sevt_01def...",
  "outcome_id": "outc_01a...",
  "result": "satisfied",
  "explanation": "All 12 criteria met: revenue projections use 5 years of historical data, ...",
  "iteration": 0,
  "usage": { "input_tokens": 2400, "output_tokens": 350, "cache_creation_input_tokens": 0, "cache_read_input_tokens": 1800 },
  "processed_at": "2026-03-25T14:03:00Z"
}
```

---

## Checking status & retrieving deliverables

**Status** - either watch the stream for `span.outcome_evaluation_end`, or poll the session and read `outcome_evaluations`:

```python
session = client.beta.sessions.retrieve(session.id)
for ev in session.outcome_evaluations:
    print(f"{ev.outcome_id}: {ev.result}")  # outc_01a...: satisfied
```

**Deliverables** - the agent writes to `/mnt/session/outputs/` (not on self-hosted sandboxes, which have no such directory). Once idle, fetch via the Files API with `scope_id=session.id`. This is the same session-outputs mechanism documented in `shared/managed-agents-environments.md` -> Session outputs (including the `managed-agents-2026-04-01` header that `files.list` needs for `scope_id`).

---

## Interaction rules & pitfalls

- **One outcome at a time.** Chain by sending the next `user.define_outcome` only after the previous one's terminal `span.outcome_evaluation_end` (`satisfied` / `max_iterations_reached` / `failed` / `interrupted`). The session retains history across chained outcomes.
- **Steering is allowed but optional.** You *may* send `user.message` events mid-outcome to nudge direction, but the agent already knows to keep working until terminal - don't send "keep going" prompts. (Exceptions: a session waiting on you (`stop_reason: requires_action`) or paused at its budget (`budget_reached`) accepts only settle events - a steering `user.message`, or a chained `user.define_outcome`, is a 400 there; with async tools (`shared/managed-agents-async-tools.md`), the steering `user.message` is usually accepted at `requires_action`. See `shared/managed-agents-events.md` § Reaching a session budget.)
- **`user.interrupt` pauses the current outcome** - it marks `result: "interrupted"` and leaves the session `idle`, ready for a new outcome or conversational turn. (Exception: sent while paused at the session budget, the interrupt is accepted and ignored and the outcome stays active - see `shared/managed-agents-events.md` § Reaching a session budget.)
- **After terminal, the session is reusable** - continue conversationally or define a new outcome.
- **Outcome != session-create field.** Don't put `outcome`, `rubric`, or `description` on `sessions.create()` - outcomes are always sent as a `user.define_outcome` event.
- **Idle-break gate is unchanged.** In your drain loop, keep using `event.type === 'session.status_idle' && event.stop_reason?.type !== 'requires_action'` - do **not** gate on `span.outcome_evaluation_end` alone (on `needs_revision` the session keeps running). See `shared/managed-agents-client-patterns.md` Pattern 5.

For the raw HTTP shapes and per-language SDK bindings beyond Python, fetch `https://platform.claude.com/docs/en/managed-agents/define-outcomes.md` (see `shared/live-sources.md`).
