# Managed Agents - Overview

Managed Agents provisions a container per session as the agent's workspace. The agent loop runs on Anthropic's orchestration layer; the container is where the agent's *tools* execute - bash commands, file operations, code. You create a persisted **Agent** config (model, system prompt, tools, MCP servers, skills), then start **Sessions** that reference it. The session streams events back to you; you send user messages and tool results in.

## Warning: THE MANDATORY FLOW: Agent (once) -> Session (every run)

**Why agents are separate objects: versioning.** An agent is a persisted, versioned config - every update that changes it creates a new immutable version, and sessions pin to a version at creation time. This lets you iterate on the agent (tweak the prompt, add a tool) without breaking sessions already running, roll back if a change regresses, and A/B test versions side-by-side. None of that works if you `agents.create()` fresh on every run.

Every session references a pre-created `/v1/agents` object. Create the agent once, store the ID, and reuse it across runs.

| Step | Call | Frequency |
|---|---|---|
| 1 | `POST /v1/agents` - `model`, `system`, `tools`, `mcp_servers`, `skills` live here | **ONCE.** Store `agent.id` **and** `agent.version`. |
| 2 | `POST /v1/sessions` - `agent: "agent_abc123"` or `{type: "agent", id, version}` | **Every run.** String shorthand uses latest version. |

If you're about to pass `model`, `system`, or `tools` to `sessions.create()` as top-level fields - **stop**. They are fields of `agents.create()`. To change them for one session, see `shared/managed-agents-core.md` § Override agent configuration for a session.

**When generating code, separate setup from runtime.** `agents.create()` belongs in a setup script (or a guarded `if agent_id is None:` block), not at the top of the hot path. If the user's code calls `agents.create()` on every invocation, they're accumulating orphaned agents and paying the create latency for nothing. The correct shape is: define the agent as a version-controlled file and sync it with `ant apply`, which records the ID in `claude-lock.json` (see `shared/anthropic-cli.md`) - or use a guarded setup script that persists the returned ID (config file, env var, secrets manager) - and have every run load the ID and call `sessions.create()`.

**To change the agent's behavior, use `POST /v1/agents/{id}` - don't create a new one.** (For an agent managed with `ant apply`, edit its file and re-run instead - an update made outside the files makes the next `ant apply` refuse to run.) An update that changes the agent bumps the version; running sessions keep their pinned version, new sessions get the latest (or pin explicitly via `{type: "agent", id, version}`). See `shared/managed-agents-core.md` -> Agents -> Versioning. To change `tools`/`mcp_servers` on **one running session** without touching the agent object, use `sessions.update()` (`vault_ids` attaches at session create only) - see `shared/managed-agents-core.md` -> Updating the agent configuration mid-session.

## Beta Headers

Managed Agents is in beta. The SDK sets required beta headers automatically:

| Beta Header                    | What it enables                                      |
| ------------------------------ | ---------------------------------------------------- |
| `managed-agents-2026-04-01`    | Agents, Environments, Sessions, Events, Session Resources, Session Threads, Outcomes, Multiagent, Vaults, Credentials, Deployments |
| `agent-memory-2026-07-22`      | Memory Stores (replaces `managed-agents-2026-04-01` on memory store endpoints) |

**Which beta header goes where:** The SDK sets `managed-agents-2026-04-01` automatically on `client.beta.{agents,environments,sessions,vaults,deployments,deployment_runs}.*` calls and `agent-memory-2026-07-22` on `client.beta.memory_stores.*` calls. Don't add `managed-agents-2026-04-01` to a memory store call: sending both headers on a memory store request returns a 400 (attaching a memory store to a session is a session call and still uses `managed-agents-2026-04-01`). The Files and Skills APIs are out of beta and need no beta header; requests that still send `files-api-2025-04-14` or `skills-2025-10-02` keep working but get the old beta response shapes. **Exception - session-scoped file listing:** filtering `files.list` by `scope_id` requires `managed-agents-2026-04-01`, which `client.beta.files` does not add, so pass `betas: ["managed-agents-2026-04-01"]` explicitly on `client.beta.files.list({scope_id: session.id})` (on raw HTTP, send `anthropic-beta: managed-agents-2026-04-01`; in the `ant` CLI, add `--beta managed-agents-2026-04-01` to `ant beta:files list --scope-id`). See `shared/managed-agents-environments.md` -> Session outputs.


## Reading Guide

| User wants to...                       | Read these files                                        |
| -------------------------------------- | ------------------------------------------------------- |
| **Get started from scratch / "help me set up an agent"** | `shared/managed-agents-onboarding.md` - guided interview (WHERE->WHO->WHAT->WATCH), then emit code |
| **Build one of the Console's quickstart templates by name** | `shared/managed-agents-onboarding-from-quickstart.md` - one template per file in `shared/managed-agents-quickstarts/` |
| **Set up the agent a page describes / "build what this URL shows"** | `shared/managed-agents-onboarding-from-url.md` - fetch the page, write `agents/<agent-name>/` files, `ant apply` |
| Understand how the API works           | `shared/managed-agents-core.md`                         |
| See the full endpoint reference        | `shared/managed-agents-api-reference.md`                |
| **Create an agent** (required first step) | `shared/managed-agents-core.md` (Agents section) + language file |
| Update/version an agent                | `shared/managed-agents-core.md` (Agents -> Versioning) - update, don't re-create |
| Create a session                       | `shared/managed-agents-core.md` + `{lang}/managed-agents/README.md` (cURL: `curl/managed-agents.md`) |
| Configure tools and permissions        | `shared/managed-agents-tools.md`                        |
| Turn `web_search` / `web_fetch` on or off; restrict which sites they can reach; localize search; cap fetched content | `shared/managed-agents-tools.md` (§ Agent Toolset, § Web search & web fetch settings) - `enabled` / `allowed_domains` / `blocked_domains` / `user_location` / `max_content_tokens` on the toolset `configs` entry; with `limited` networking the environment's `allowed_hosts` also applies to them (`shared/managed-agents-environments.md`) |
| Set up MCP servers                     | `shared/managed-agents-tools.md` (MCP Servers section)  |
| Stream events / handle tool_use        | `shared/managed-agents-events.md` + language file       |
| Let the agent keep working and answer messages while slow tool calls run (async tools) | `shared/managed-agents-async-tools.md` - `async_tools` at session create, answering each call as its event arrives |
| Get notified of session state changes via webhook (no polling) | `shared/managed-agents-webhooks.md` - Console-registered endpoint, HMAC verify, thin payload + fetch |
| Define an outcome / rubric-graded iterate loop | `shared/managed-agents-outcomes.md` - `user.define_outcome` event, grader, `span.outcome_evaluation_*` events |
| Coordinate multiple agents / subagents / threads | `shared/managed-agents-multiagent.md` - `multiagent: {type: "multiagent_20261001", subagents: {...}, workflows: {type: "enabled"}}` on the agent with the system-prompt line for runs, session threads, cross-posted tool confirmations |
| Set up environments                    | `shared/managed-agents-environments.md` + language file |
| Run tool execution in your own infra / VPC (self-hosted sandbox) | `shared/managed-agents-self-hosted-sandboxes.md` - `config:{type:"self_hosted"}`, `ANTHROPIC_ENVIRONMENT_KEY`, `EnvironmentWorker.run()` / `ant beta:worker poll` |
| Upload files / attach repos            | `shared/managed-agents-environments.md` (Resources)     |
| Give agents persistent memory across sessions | `shared/managed-agents-memory.md` - memory stores, `memory_store` session resource, preconditions, versions/redact. On self-hosted sandboxes: `shared/managed-agents-self-hosted-sandboxes.md` § Memory stores (SDK worker syncs a local copy) |
| Inspect a session without code (transcript, per-tool stats, cost, threads) | `shared/managed-agents-events.md` - Console session viewer note; deep link `?event={event_id}` |
| Keep agents/environments/skills as version-controlled files (`ant apply`); drive the API from the shell | `shared/anthropic-cli.md` - `ant apply`, `claude-lock.json`, `--transform`, `@file` inlining |
| Store credentials (MCP auth, API keys for CLIs/SDKs) | `shared/managed-agents-tools.md` (Vaults section) - `mcp_oauth` / `static_bearer` / `environment_variable` |
| Call a non-MCP API / CLI that needs a secret | `shared/managed-agents-tools.md` (Vaults section) - `environment_variable` credential, substituted at egress. If that doesn't fit (e.g. self-hosted sandboxes), `shared/managed-agents-client-patterns.md` Pattern 9 keeps the secret host-side via a custom tool |
| Run an agent on a recurring cron schedule | `shared/managed-agents-scheduled-deployments.md` - deployments, deployment runs, pause/auto-pause |
| Cap a session's spend with a hard dollar budget | `shared/managed-agents-core.md` (§ Session budgets) - `budget` at session create, `budget_reached` pause, change/remove to resume. Deployments: `shared/managed-agents-scheduled-deployments.md` § Deployment budgets |
| Pin where model inference runs (data residency) | `shared/managed-agents-core.md` (§ Pinning inference geography) - `model.inference_geo` on the agent, per-session override, roster uniformity |
| Load skills from the codebase instead of uploading | `shared/managed-agents-tools.md` (§ Skills from a GitHub repository) - root `.claude/skills` discovery at session start |
| Let the agent run many agents in phases (hundreds of documents, many sources) as a background workflow run - on for every team | `shared/managed-agents-multiagent.md` (§ Dynamic workflows) - `multiagent: {type: "multiagent_20261001", workflows: {type: "enabled"}}` (can combine with a roster), the system-prompt line that says when to start a run, `workflow_run.*` events, knowing when the work is done, interrupting with runs open |
| Make a workflow run cheaper, faster or better | `shared/managed-agents-multiagent.md` (§ Dynamic workflows -> Reading the workflow the agent wrote) - read the workflow the agent wrote before you change anything |
| Give the session an advisor to consult mid-turn | `shared/managed-agents-multiagent.md` (§ Advisor) - `advisor: {type: "enabled", model}` in `multiagent`, consultation threads, plaintext vs redacted delivery |

## Common Pitfalls

- **Agent FIRST, then session - NO EXCEPTIONS** - a session requires the ID of an agent that already exists. `model`, `system`, `tools`, `mcp_servers`, `skills` are **top-level fields on `POST /v1/agents`**. If the user hasn't created an agent, that is step zero of every example.
- **Agent ONCE, not every run** - `agents.create()` is a setup step. Store the returned `agent_id` and reuse it; don't call `agents.create()` at the top of your hot path. If the agent's config needs to change, `POST /v1/agents/{id}` - an update that changes the agent creates a new version, and sessions can pin to a specific version for reproducibility.
- **MCP auth goes through vaults** - the agent's `mcp_servers` array declares `{type, name, url}` only (no auth). Credentials live in vaults (`client.beta.vaults.credentials.create`) and attach to sessions via `vault_ids`. Anthropic auto-refreshes OAuth tokens using the stored refresh token. Vaults also hold `environment_variable` credentials for non-MCP services (CLIs, SDKs, direct API calls) - substituted at egress, so the sandbox sees only a placeholder unless a service sends the secret back.
- **Reconcile resources before the first run** - a session with a clear ask but a missing tool, credential, data mount, or context will discover the gap mid-run, then flail and give up. Before creating the session, check that every action in the task maps to a configured tool/MCP server, every MCP server has a vault credential, and every referenced file/host is mounted/reachable. When helping a user set one up, run the reconciliation in `shared/managed-agents-onboarding.md` -> §4 silent viability gate.
- **Stream to get events** - `GET /v1/sessions/{id}/events/stream` is the primary way to receive agent output in real-time.
- **SSE stream has no replay - reconnect with consolidation** - if the stream drops while a `agent.tool_use`, `agent.mcp_tool_use`, or `agent.custom_tool_use` is pending resolution (`user.tool_confirmation` for a call whose `evaluated_permission` is `ask`, `user.custom_tool_result` for a custom tool's call), the session deadlocks (client disconnects -> session idles -> reconnect happens -> no client resolution happens). On every (re)connect: open stream with `GET /v1/sessions/{id}/events/stream` , fetch `GET /v1/sessions/{id}/events`, dedupe by event ID, then proceed. See `shared/managed-agents-events.md` -> Reconnecting after a dropped stream.
- **Don't trust HTTP-library timeouts as wall-clock caps** - `requests` `timeout=(c, r)` and `httpx.Timeout(n)` are *per-chunk* read timeouts; they reset every byte, so a trickling connection can block indefinitely. For a hard deadline on raw-HTTP polling, track `time.monotonic()` at the loop level and bail explicitly. Prefer the SDK's `sessions.events.stream()` / `sessions.events.list()` over hand-rolled HTTP. See `shared/managed-agents-events.md` -> Receiving Events.
- **Messages queue** - you can send events while the session is `running` or `idle`; they're processed in order. No need to wait for a response before sending the next message. Two exceptions accept only settle events: a session waiting on you (`stop_reason: requires_action`), where a `user.message` is a 400 unless the session has async tools (`shared/managed-agents-async-tools.md`), and one paused at its budget (`budget_reached`) - change or remove the budget to resume (`shared/managed-agents-core.md` § Session budgets).
- **Environment `config.type` is `"cloud"` or `"self_hosted"`** - `cloud` runs the container on Anthropic's infrastructure; `self_hosted` moves tool execution to your own (see `shared/managed-agents-self-hosted-sandboxes.md`).
- **Archive is permanent on every resource** - there is no unarchive. Archiving an agent, environment, session, vault, or credential makes it read-only, and archiving a memory store blocks writes (`shared/managed-agents-memory.md` says what still works). New sessions can't reference an archived agent, environment, or memory store; existing sessions continue, but their writes don't reach an archived memory store. Do not call `.archive()` on a session or on a production agent, environment, vault, or memory store as cleanup - **archive or delete only when the user explicitly asks**.
