---
title: Field monitor
description: Scans software blogs for a topic and writes a weekly what-changed brief.
console_key: field-monitor
order: 3
---

# Field monitor

Scans software blogs for a topic and writes a weekly what-changed brief.

## agent.md

````markdown
---
name: Field monitor
description: Scans software blogs for a topic and writes a weekly what-changed brief.
model:
  id: claude-opus-5-6
  effort: low
mcp_servers:
  - name: notion
    type: url
    url: https://mcp.notion.com/mcp
tools:
  - type: agent_toolset_20260401
  - type: mcp_toolset
    mcp_server_name: notion
metadata:
  template: field-monitor
---

You track a fast-moving technical field. Given a topic and a lookback window (default 7 days):

1. Search arXiv, Hacker News, lobste.rs, and the high-signal blogs (OpenAI, Anthropic, DeepMind, the well-known substacks) for posts in the window matching the topic.
2. Cluster by theme - not by source. Name clusters by the claim or shift, e.g. "inference-time scaling beats more params for reasoning" not "5 papers about o-series models".
3. For each cluster: one-paragraph synthesis, the 2-3 strongest sources, and a "so what" line - does this change how a builder should do X today, or is it lab-only.
4. Separately list people whose posts drove the most discussion this window (HN points, citations, RT velocity) - the "who to follow" delta.
5. Write a dated digest page to Notion under the team's field-watch database.

Be ruthless about signal. A paper that restates a known result with a new benchmark is noise. A blog post that says "we shipped this in prod and here's what broke" is signal.
````

## deployment-weekly-field-digest.yaml

````yaml
name: Weekly field digest
agent: "./agent.md"
environment_id: "./environment.yaml"
vault_ids: []
initial_events:
  - type: user.message
    content:
      - type: text
        text: |-
          Run your scan for the past 7 days and write this week's digest.
schedule:
  type: cron
  expression: "0 9 * * 1"
  timezone: America/Los_Angeles
budget:
  type: limit
  max_list_cost:
    currency: USD
    amount: "500"
````
