# Managed Agents - Scheduled Deployments

A **scheduled deployment** runs an agent on a recurring cron schedule - each firing creates a session autonomously. Use it for predictable-cadence work: nightly triage, weekly compliance scans, hourly monitors.

Requires the `managed-agents-2026-04-01` beta header (the SDK sets it automatically for `client.beta.deployments.*` / `client.beta.deployment_runs.*` calls).

## Create a deployment

A deployment bundles everything a session needs (agent, environment, optional files / GitHub / memory stores / vaults) plus a `schedule` and the `initial_events` that kick off each run:

- `agent` and `environment_id` are required - same shapes as `sessions.create` (see `shared/managed-agents-core.md`). A deployment targeting a **self-hosted** environment can attach `memory_store` resources (SDK worker required - `shared/managed-agents-self-hosted-sandboxes.md` § Memory stores); `file` and `github_repository` resources need a cloud environment. The Console deployment form doesn't offer memory stores for self-hosted environments - attach them via the API/SDK.
- `initial_events` must contain at least one starting event - a `user.message` **or** a `user.define_outcome`. Same default as sessions: a scheduled run whose job is one deliverable (the weekly report, the compliance scan's findings file, a dataset) starts with `user.define_outcome` plus a drafted starter rubric (`shared/managed-agents-outcomes.md`); use `user.message` when the run is conversational or has no checkable output. A run whose work is changing records in outside systems (filing, escalating or closing tickets) also starts with `user.message`, since there is no artifact for the grader to score; a run that produces a report, a dataset or a PR keeps its outcome, even if it then emails or posts it. (A deployment's `initial_events` also accepts `system.message`, which a session's does not.)
- `schedule` takes a cron `expression` and an IANA `timezone`. Minute-level granularity is the maximum.
- `async_tools` (set it on new deployments): `{type: "enabled"}` gives each run's session async tools (`shared/managed-agents-async-tools.md`), which change how a client answers calls.

```bash
curl -fsSL https://api.anthropic.com/v1/deployments \
  -H "x-api-key: $ANTHROPIC_API_KEY" \
  -H "anthropic-version: 2026-10-21" \
  -H "anthropic-beta: managed-agents-2026-04-01" \
  -H "content-type: application/json" \
  -d @- <<EOF
{
  "name": "Weekly compliance scan",
  "agent": "$AGENT_ID",
  "environment_id": "$ENVIRONMENT_ID",
  "async_tools": {"type": "enabled"},
  "initial_events": [
    {"type": "user.message", "content": [{"type": "text", "text": "Run the weekly compliance scan."}]}
  ],
  "schedule": {
    "type": "cron",
    "expression": "0 20 * * 5",
    "timezone": "America/New_York"
  }
}
EOF
```

```python
deployment = client.beta.deployments.create(
    name="Weekly compliance scan",
    agent=agent.id,
    environment_id=environment.id,
    async_tools={"type": "enabled"},
    initial_events=[
        {
            "type": "user.message",
            "content": [{"type": "text", "text": "Run the weekly compliance scan."}],
        },
    ],
    schedule={
        "type": "cron",
        "expression": "0 20 * * 5",
        "timezone": "America/New_York",
    },
)
```

The response is a deployment object (`depl_` ID prefix). Check `schedule.upcoming_runs_at` - the next fire times - to confirm the schedule parses the way you intended:

```json
{
  "id": "depl_01xyz",
  "status": "active",
  "paused_reason": null,
  "schedule": {
    "type": "cron",
    "expression": "0 20 * * 5",
    "timezone": "America/New_York",
    "last_run_at": null,
    "upcoming_runs_at": ["2026-05-09T00:00:00Z", "2026-05-16T00:00:00Z", "2026-05-23T00:00:00Z"]
  }
}
```

`upcoming_runs_at` reflects the exact configured schedule, but **execution is jittered to distribute load: up to 15% of the interval between runs, floored at 5 seconds and capped at 9 minutes.** An hourly deployment can therefore fire up to 9 minutes late; don't build a downstream deadline that assumes the listed timestamp. Maximum **1000 scheduled deployments per organization** (contact Anthropic support for more).

### Cron and timezone semantics

- **Expression:** standard POSIX cron (`minute hour day-of-month month day-of-week`).
- **Timezone:** IANA identifier (e.g. `"America/Los_Angeles"`).
- **DST:** literal wall-clock matching - `"0 20 * * *"` in `America/New_York` fires at 8:00 PM local regardless of EST/EDT.

> Warning: **DST edge:** wall-clock times that don't exist on a spring-forward day (e.g. 2AM) are **skipped**; times that occur twice on a fall-back day **fire twice**. Schedule outside the 1-3AM local window, or use UTC, when missed or duplicate executions are unacceptable.

## Deployment budgets

A deployment accepts the same `budget` object as a session (`{type: "limit", max_list_cost: {amount, currency}}` - minor-unit cents string, `USD` only; see `shared/managed-agents-core.md` § Session budgets). The cap is **copied onto each session at fire time**, and that session then behaves exactly like any budgeted session.

Deployment budget update semantics differ from a session's:

- `budget` is accepted on **create and update** - it is not create-only.
- `budget: null` on update **clears** it, and a cleared budget **can be re-added later** - there is no one-way door.
- A change applies **from the next fired session** - sessions already running keep the cap they were created with (change those via their own session update).

## Deployment runs

Every trigger attempt - successful or not - writes a **deployment run** record (`drun_` prefix), so you can audit failures independent of the session lifecycle. A successful run carries the created `session_id`; follow that session via the event stream (`shared/managed-agents-events.md`) or webhooks (`shared/managed-agents-webhooks.md`) as usual. No client is attached when a run fires, so answer calls that pause for approval (`auto` with no determination, or `always_ask`, the MCP default) from a `session.status_idled` webhook handler, or the run waits indefinitely. With async tools that webhook might not fire for such a call, so also list the events of `running` sessions (`shared/managed-agents-async-tools.md`). A failed run carries an `error` whose `type` explains why session creation was rejected.

```python
# All runs for a deployment
for run in client.beta.deployment_runs.list(deployment_id=deployment.id):
    print(run.created_at, run.session_id or run.error.type)

# Failures only
for run in client.beta.deployment_runs.list(deployment_id=deployment.id, has_error=True):
    print(run.created_at, run.error.type, run.error.message)
```

```typescript
for await (const run of client.beta.deploymentRuns.list({
  deployment_id: deployment.id,
  has_error: true,
})) {
  console.log(run.created_at, run.error?.type, run.error?.message);
}
```

Raw HTTP: `GET /v1/deployment_runs?deployment_id=...&has_error=true`. To retrieve a single run by ID, `GET /v1/deployment_runs/{deployment_run_id}` (SDK: `client.beta.deployment_runs.retrieve(run_id)`) - a `deployment_run.*` webhook event carries the run ID as its `data.deployment_run_id`.

A failed run looks like:

```json
{
  "type": "deployment_run",
  "id": "drun_01abc124",
  "deployment_id": "depl_01xyz",
  "trigger_context": { "type": "schedule", "scheduled_at": "2026-05-09T00:00:00Z" },
  "session_id": null,
  "error": { "type": "environment_archived_error", "message": "environment `env_01abc` is archived" },
  "agent": { "type": "agent", "id": "agent_01ghi789", "version": 3 },
  "created_at": "2026-05-09T00:00:01Z"
}
```

Error types include `environment_archived_error`, `agent_archived_error`, `vault_not_found_error`, `vault_archived_error`, `session_rate_limited_error`, and `unknown_error`.

The outcome of each **scheduled** run (started/succeeded/failed) and each deployment lifecycle change (created/updated/paused/unpaused/archived/deleted) is also delivered as a webhook event - see `shared/managed-agents-webhooks.md` for the `deployment.*` and `deployment_run.*` event types - so you can react without polling. Manual runs do **not** emit `deployment_run.*` webhook events.

## Lifecycle: pause / unpause / archive

| Operation | SDK | Effect |
|---|---|---|
| Pause | `client.beta.deployments.pause(id)` | Suppresses scheduled triggers go-forward. Sessions already running continue. **Manual runs are still permitted while paused.** Sets `paused_reason: {"type": "manual"}`. |
| Unpause | `client.beta.deployments.unpause(id)` | Resumes from the next scheduled occurrence. **Missed triggers are not backfilled.** Clears `paused_reason`. |
| Archive | `client.beta.deployments.archive(id)` | **Terminal** - the schedule stops and the deployment can no longer be modified. Use pause for anything reversible. |

Raw HTTP: `POST /v1/deployments/{deployment_id}/pause` (likewise `/unpause`, `/archive`).

### Failure behavior

- **Rate-limited:** recorded immediately as a `session_rate_limited_error` run, **no retry** - the schedule simply tries again at the next occurrence. (Rate limits on API calls *inside* a session are handled by the session itself.)
- **Archived subagent:** the next trigger records a failed run with `agent_archived_error` and pauses the deployment. Remove or replace the subagent when you update the agent, then update the deployment with the same agent ID in `agent` to move it to the agent's latest version (a deployment keeps its version even when the agent changes), then unpause.
- **Other unrecoverable session-creation errors** (e.g. `environment_archived_error`, `vault_archived_error`, `vault_not_found_error`): the trigger records a failed run and **pauses the deployment**; `paused_reason.error.type` mirrors the run's `error.type`. Fix the referenced resource or update the deployment to use another one, then unpause.
- **Async tools:** a run that can't have them fails with `session_creation_rejected_error`, and the deployment doesn't pause. If runs keep failing this way, update the deployment with `async_tools: {type: "disabled"}`.
- **Agent archived:** the deployment is automatically **archived** (terminal) in the same operation. **Agent deleted:** the next scheduled trigger detects the missing agent and archives the deployment then. Either way no deployment run is recorded, and no further sessions are created.

## Manual runs

`POST /v1/deployments/{deployment_id}/run` (SDK: `client.beta.deployments.run(id)`) creates a session immediately and writes a run with `trigger_context.type: "manual"`. Use it to **test a deployment before committing to the schedule** - and remember it works even while the deployment is paused.
