# Managed Agents - Self-Hosted Sandboxes

With `config.type: "self_hosted"`, the **agent loop stays on Anthropic's orchestration layer** but **tool execution moves to infrastructure you control** - bash, file ops, and code run inside your container, so filesystem contents and the sandbox's network egress never leave your environment. (`web_search` / `web_fetch` are the exception: they run on Anthropic's servers in both environment types - turn them off or restrict them with `allowed_domains` / `blocked_domains` in the agent toolset, `shared/managed-agents-tools.md` § Agent Toolset and § Web search & web fetch settings.) Tool inputs/outputs still flow to Anthropic's control plane so the model can see results; the agent's skills and the contents of any attached memory stores are stored by Anthropic and copied into your sandbox for the session (memory changes sync back - see § Memory stores). Contrast with `config.type: "cloud"`, where Anthropic runs the container. Connectivity is **outbound-only**: your worker long-polls Anthropic's work queue; Anthropic never dials into your network.

## Flow

```
1. Create environment:      config: {type: "self_hosted"}        -> env_...
2. Generate environment key (Console, on the environment page)   -> sk-ant-oat01-...  as ANTHROPIC_ENVIRONMENT_KEY
3. Run a worker:            EnvironmentWorker.run()  or  ant beta:worker poll
4. Sessions reference       environment_id=env_... exactly as for cloud
```

## Create the environment

```python
client = anthropic.Anthropic()

environment = client.beta.environments.create(
    name="self-hosted", config={"type": "self_hosted"}
)
```

`{"type": "self_hosted"}` is the entire config - there are no pool, capacity, or networking sub-fields; you control those on your side.

## Run a worker - SDK (primary path)

`EnvironmentWorker` wraps the poll -> dispatch -> tool-execute loop. `.run()` is the always-on loop (loops until cancelled). `.handle_item()` / `.handleItem()` / `.HandleItem()` services **one already-claimed** work item without polling - IDs fall back to `ANTHROPIC_WORK_ID` / `ANTHROPIC_ENVIRONMENT_ID` / `ANTHROPIC_SESSION_ID`, the key to the worker's own `environment_key` and then `ANTHROPIC_ENVIRONMENT_KEY`, and the per-session secret to `ANTHROPIC_WORK_SECRET`, so inside an `ant beta:worker poll --on-work` container it needs no arguments. It ignores (and force-stops) non-session work items itself. There is no `run_one()`; claiming is done by `.run()` or by the mid-level poller (below).

**Python - always-on:**

```python
import asyncio
import contextlib
import os
import signal
from anthropic import AsyncAnthropic
from anthropic.lib.environments import EnvironmentWorker


async def main() -> None:
    environment_key = os.environ["ANTHROPIC_ENVIRONMENT_KEY"]
    environment_id = os.environ["ANTHROPIC_ENVIRONMENT_ID"]
    async with AsyncAnthropic(auth_token=environment_key) as client:
        worker = EnvironmentWorker(
            client,
            environment_id=environment_id,
            environment_key=environment_key,
            workdir="/workspace",
        )
        task = asyncio.create_task(worker.run())
        # Cancel the task (don't kill the process): the worker stops its in-flight
        # work item and uploads changed memory files before exiting.
        loop = asyncio.get_running_loop()
        for signum in (signal.SIGINT, signal.SIGTERM):
            loop.add_signal_handler(signum, task.cancel)
        with contextlib.suppress(asyncio.CancelledError):
            await task


asyncio.run(main())
```

**TypeScript - always-on:**

```typescript
import Anthropic from "@anthropic-ai/sdk";
import { EnvironmentWorker } from "@anthropic-ai/sdk/helpers/beta/environments";

const environmentKey = process.env.ANTHROPIC_ENVIRONMENT_KEY!;
const environmentId = process.env.ANTHROPIC_ENVIRONMENT_ID!;
const client = new Anthropic({ authToken: environmentKey });
const ctrl = new AbortController();
process.once("SIGTERM", () => ctrl.abort());
process.once("SIGINT", () => ctrl.abort());

await new EnvironmentWorker({
  client,
  environmentId,
  environmentKey,
  workdir: "/workspace",
  signal: ctrl.signal
}).run();
```

**Customizing tools.** `EnvironmentWorker` runs the built-in toolset by default. To add or replace tools, use `AgentToolContext(workdir=, client=, session_id=)` with `beta_agent_toolset(env)` / `betaAgentToolset(env)` and pass the resulting tools to the lower-level `tool_runner()`. Before you set `auto` or `always_ask` on a custom tool, upgrade the SDK that serves it (`shared/managed-agents-tools.md` § Custom Tools). Skills attached to the agent are downloaded into `{workdir}/skills/<name>/` before tool calls begin (`AgentToolContext` handles this when given `client` and `session_id`). Downloaded skill files are marked executable automatically by the CLI and SDK; if you implement skills download yourself, you set permissions.

> **Runtime deps:** the SDK helpers require `/bin/bash` at that exact path (not consulted via `PATH`). The TypeScript SDK additionally requires `unzip` and `tar` on `PATH` and Node.js 22+; Python and Go use their standard libraries for archive extraction. Memory stores additionally need a POSIX host (Linux or macOS - not Windows, the worker opens memory files with `O_NOFOLLOW`) with a writable `/mnt/memory` - see § Memory stores.

**File-tool confinement.** `AgentToolContext` confines `read`/`write`/`edit`/`glob`/`grep` to the working directory plus `allowed_roots` (`allowedRoots` / `AllowedRoots`); `write` and `edit` also refuse paths under `read_only_roots` (`readOnlyRoots` / `ReadOnlyRoots`). `EnvironmentWorker` adds the session's memory store directories to these lists itself. This is a guardrail for the file tools only - it does **not** constrain `bash`. The old `unrestricted_paths` option is no longer accepted (passing it raises); add directories to `allowed_roots` instead.

## Run a worker - `ant` CLI (fixed tools)

The `ant` CLI ships a worker with the fixed built-in toolset (`bash`, `read`, `write`, `edit`, `glob`, `grep`). Install per `shared/anthropic-cli.md`, then:

```sh
export ANTHROPIC_ENVIRONMENT_KEY=sk-ant-oat01-...
ant beta:worker poll --environment-id env_... --workdir /workspace
```

- `--workdir` is the directory tools operate in (default `.`); tool calls are sandboxed to it.
- `--environment-key` overrides the env var.
- `--on-work <script>` runs your script per work item (e.g. to spin a fresh container per session - see Container orchestration below).
- `--unrestricted-paths`, `--max-idle` (default `60s`), `--log-format` - see `ant beta:worker poll --help`.
- Flags fall back to env vars (`ANTHROPIC_ENVIRONMENT_ID`, `ANTHROPIC_ENVIRONMENT_KEY`).
- Exits cleanly on SIGTERM/SIGINT after draining in-flight work.
- **Fixed toolset** - for custom tools, use the SDK worker above.
- **Does not mount memory stores.** A session that attaches one still runs, but the agent finds nothing at the store's `/mnt/memory/<store-name>/` directory and nothing syncs back. To combine the CLI poller with memory stores, keep `ant beta:worker poll --on-work` on the host and run the **SDK** worker (`EnvironmentWorker.handle_item()`) inside the per-session sandbox - see § Memory stores -> Sandbox-per-session.

Inside an `--on-work` container, run `ant beta:worker run --workdir <dir>` as the entrypoint (or the SDK worker, if the session needs memory stores).

## Webhook-driven wake (instead of always-on)

Register a webhook for `session.status_run_started` (see `shared/managed-agents-webhooks.md`), verify the delivery, then **drain** the queue with the poller (`drain=True` stops when it's empty; `block_ms=None` is non-blocking; `auto_stop=False` because `handle_item` force-stops the item itself) and hand each claimed item to `handle_item()`. **Don't `await` the drain inside the HTTP handler** - a session run outlives the webhook delivery timeout, so acknowledge the delivery and run the drain as a background task (`asyncio.create_task` / a detached promise / a goroutine off `context.Background()`), keeping the process alive until it finishes:

```python
import asyncio
import os
import anthropic

environment_key = os.environ["ANTHROPIC_ENVIRONMENT_KEY"]
environment_id = os.environ["ANTHROPIC_ENVIRONMENT_ID"]
client = anthropic.AsyncAnthropic(
    auth_token=environment_key,
)  # reads ANTHROPIC_WEBHOOK_SIGNING_KEY from env for webhooks.unwrap()


async def handle(raw: bytes, headers: dict[str, str]) -> dict:
    event = client.beta.webhooks.unwrap(raw.decode(), headers=headers)
    if event.data.type != "session.status_run_started":
        return {"status": "ignored"}
    asyncio.create_task(drain())  # keep a reference if your framework may GC it
    return {"status": "accepted"}


async def drain() -> None:
    async for work in client.beta.environments.work.poller(
        environment_id=environment_id,
        environment_key=environment_key,
        block_ms=None,
        reclaim_older_than_ms=2000,
        drain=True,
        auto_stop=False,
    ):
        await client.beta.environments.work.worker(workdir="/workspace").handle_item(
            work_id=work.id,
            environment_id=environment_id,
            session_id=work.data.id,
            environment_key=environment_key,
            work_secret=work.secret,  # lets the worker mount the session's memory stores
        )
```

TypeScript: same shape with `client.beta.webhooks.unwrap(body, {headers})`, `client.beta.environments.work.poller({environmentId, environmentKey, blockMs: null, reclaimOlderThanMs: 2000, drain: true, autoStop: false})`, and `client.beta.environments.work.worker({workdir}).handleItem({workId, environmentId, sessionId, environmentKey, workSecret: work.secret})`. Go: no `RunOne` convenience either - `environments.NewWorkPoller(ctx, client, environments.WorkPollerOptions{EnvironmentID, EnvironmentKey, BlockMs: param.Null[int64](), ReclaimOlderThanMs: param.NewOpt[int64](2000), Drain: true, AutoStop: param.NewOpt(false)})`, then `worker.HandleItem(ctx, environments.HandleItemOptions{WorkID: item.ID, EnvironmentID: item.EnvironmentID, SessionID: item.Data.ID, EnvironmentKey, WorkSecret: item.Secret})` per `poller.Next()` item, in a goroutine off `context.Background()`. Always pass the work item's `secret` through, or sessions with memory stores fail at claim time. `handle_item` skips non-session work items itself, so the drain loop needs no `work.data.type` check.

## Container orchestration (mid-level)

`EnvironmentWorker.run()` polls and executes tools in the same process. To run each session in its **own** container, use the mid-level poller in a thin orchestrator - Python `client.beta.environments.work.poller(environment_id=, environment_key=, drain=, block_ms=, reclaim_older_than_ms=, auto_stop=)`; TypeScript `new WorkPoller({client, environmentId, environmentKey, autoStop})` from `@anthropic-ai/sdk/helpers/beta/environments` - and, for each yielded `work` item, start a fresh container with these env vars injected, whose entrypoint runs `ant beta:worker run` or an `EnvironmentWorker(...).handle_item()` (required if the session attaches memory stores). `block_ms` is 1-999 (or `None` for non-blocking); `reclaim_older_than_ms` re-claims items leased to a dead worker; `drain` stops once the queue is empty; `auto_stop` posts a stop signal after the iterator exits (set `False` when the launched container owns the stop call). Go: `environments.NewWorkPoller(ctx, client, environments.WorkPollerOptions{EnvironmentID, EnvironmentKey, BlockMs, ReclaimOlderThanMs, Drain, AutoStop: param.NewOpt(false)})` with `poller.Next()` / `poller.Current()` / `poller.Err()`.

| Env var | Value |
|---|---|
| `ANTHROPIC_SESSION_ID` | `work.data.id` |
| `ANTHROPIC_WORK_ID` | `work.id` |
| `ANTHROPIC_ENVIRONMENT_ID` | `work.environment_id` |
| `ANTHROPIC_BASE_URL` | pass through |
| `ANTHROPIC_WORK_SECRET` | `work.secret` - the per-session credential the worker inside uses, for memory stores too. `ant beta:worker poll --on-work` does **not** set it for the spawned script; read it from the work-item JSON on stdin (`jq -r '.secret // empty'`) and pass it in. Only into the sandbox serving that session; never log it. |

Do **not** pass `ANTHROPIC_ENVIRONMENT_KEY` into the container: it gives access to every session in the environment. The worker runs on the secret alone (`ant` CLI 1.32.0, Python SDK 1.5.0, TypeScript SDK 0.125.0, Go SDK 1.72.0 or later). If its error asks for the environment key, check the version and the secret instead.

Skip items where `work.data.type != "session"` when you dispatch containers yourself (`handle_item` does this check for you).

## Memory stores

Sessions on a self-hosted environment attach memory stores exactly like cloud sessions - `resources=[{"type": "memory_store", "memory_store_id": ..., "access": ...}]` at session create, up to 8 per session (see `shared/managed-agents-memory.md`). The difference is *who materializes them*: on cloud, Anthropic mounts a live FUSE filesystem; on self-hosted, the **SDK worker** (`EnvironmentWorker`, or its `handle_item()` / `handleItem()` / `HandleItem()`) downloads a working copy and syncs it. Requires the Python, TypeScript, or Go SDK; the `ant` CLI worker and the C#/Java/PHP/Ruby/Rust SDKs don't mount stores. Not available on Claude Platform on AWS or Claude Models on Google Cloud (Anthropic managed).

**What the worker does** when it claims a work item whose session has stores attached:

1. Downloads each store to its mount path under `/mnt/memory/` - derived from the store's name, not a settable field (e.g. `/mnt/memory/user-preferences/` for a store named "User Preferences"); the same path cloud sessions use, and the session's system prompt describes it to the agent. Authenticates with the work item's per-session `secret`.
2. Adds those directories to the file tools' `allowed_roots`, and `access: "read_only"` stores to `read_only_roots`, so the agent uses the ordinary `read`/`write`/`edit`/`glob`/`grep` tools on memories.
3. Reconciles after tool calls, at most once per sync interval (default 15 s): remote changes are written to disk, files the agent changed are uploaded.
4. On session end: final sync, flushes pending uploads for up to 30 s, removes the directories. A worker that is *cancelled* mid-session skips the final sync but still uploads changed files and removes the directories; a worker that is *killed* runs no teardown at all.

The store on Anthropic's side remains the source of truth - memory versions, redaction, and Console viewing/editing work as for cloud sessions, and the agent's memory reads/writes appear in the event stream as ordinary tool events. Because sync is interval-based, a change written by one self-hosted session is visible to another running session only after both have synced (typically well under a minute); cloud sessions see each other's changes almost immediately. Each store directory holds a marker file `.anthropic-memory-store` - leave it alone; the worker won't sync a directory whose marker is missing or altered.

**Prepare the host.** POSIX (Linux/macOS) only; a case-sensitive filesystem is recommended. Before starting the worker:

```bash
sudo mkdir -p /mnt/memory && sudo chown "$USER" /mnt/memory
```

Do **not** create the per-store directories yourself - the worker creates each store's directory when a session starts, **refuses the work item if something already exists at that path**, and removes it at session end. Two rules follow: (a) two sessions can't mount the same store on one host simultaneously (they need the same path) - give each session its own sandbox; (b) stop workers gracefully. `EnvironmentWorker` installs no signal handlers: wire SIGTERM/SIGINT to cancellation yourself (abort the `signal` in TypeScript, cancel the context in Go, cancel the task running `run()` / `handle_item()` in Python), send SIGTERM, and allow >= 30 s before any hard kill. If a worker is killed before teardown, remove the leftover directory under `/mnt/memory/` before the next session that attaches that store - unsynced edits in it are lost.

**Sandbox-per-session** (the pattern from § Container orchestration) satisfies rule (a) automatically. Keep `ant beta:worker poll --on-work` (or the SDK poller) on the host; build the per-session image around the SDK worker instead of `ant beta:worker run` - its entrypoint constructs `EnvironmentWorker` and calls `handle_item()`, which reads the session/work/environment IDs from the `ANTHROPIC_*` vars and the per-session secret from `ANTHROPIC_WORK_SECRET` (or pass `work_secret=` / `workSecret` / `WorkSecret` explicitly). `--on-work` does not set `ANTHROPIC_WORK_SECRET` for the spawn script, so read it from the work-item JSON on stdin:

```bash
#!/bin/bash
# spawn.sh - called once per claimed work item; the work item arrives as JSON on stdin
ANTHROPIC_WORK_SECRET="$(jq -r '.secret // empty')"
export ANTHROPIC_WORK_SECRET
exec docker run --rm \
  -e ANTHROPIC_SESSION_ID -e ANTHROPIC_WORK_ID -e ANTHROPIC_ENVIRONMENT_ID \
  -e ANTHROPIC_BASE_URL -e ANTHROPIC_WORK_SECRET \
  my-sdk-worker-image
```

The per-session entrypoint is a few lines - no arguments needed, `handle_item()` reads the forwarded `ANTHROPIC_*` vars including `ANTHROPIC_WORK_SECRET`; wire signals to cancellation so a stopped container still uploads:

```python
import asyncio, contextlib, signal
from anthropic import AsyncAnthropic
from anthropic.lib.environments import EnvironmentWorker


async def main() -> None:
    async with AsyncAnthropic() as client:  # no credential here: the worker uses the work secret
        task = asyncio.create_task(EnvironmentWorker(client, workdir="/workspace").handle_item())
        loop = asyncio.get_running_loop()
        for signum in (signal.SIGINT, signal.SIGTERM):
            loop.add_signal_handler(signum, task.cancel)
        with contextlib.suppress(asyncio.CancelledError):
            await task


asyncio.run(main())
```

TypeScript: `new EnvironmentWorker({ client, workdir: "/workspace", signal: controller.signal }).handleItem()` with `process.once("SIGTERM"/"SIGINT", () => controller.abort())`. Go: `signal.NotifyContext(ctx, os.Interrupt, syscall.SIGTERM)` then `environments.NewEnvironmentWorker(client, environments.EnvironmentWorkerOptions{Workdir: "/workspace"}).HandleItem(ctx, environments.HandleItemOptions{})`.

The image needs a writable `/mnt/memory`; the memory directories need **not** be bind-mounted to the host - the worker uploads before the sandbox exits, and a discarded sandbox leaves nothing to clean up. Stop a container early with a signal the entrypoint turns into cancellation, not a kill, so that upload still runs.

**Configure sync** - two `EnvironmentWorker` options (constructor or `client.beta.environments.work.worker()` factory in Python; the options object in TypeScript; `environments.EnvironmentWorkerOptions` in Go):

| Option | Python / TypeScript / Go | Behavior |
|---|---|---|
| Sync interval | `memory_sync_interval` (seconds) / `memorySyncIntervalMs` (ms) / `MemorySyncInterval` (duration) | Default 15 s, minimum 5 s. Shorter narrows the stale window at the cost of more memory-store requests. `None` / `null` / negative duration **disables memory support entirely** - stores are neither downloaded nor synced, and a session with stores attached runs without them even though its system prompt still describes them. Only disable on workers whose sessions never attach stores. While enabled, a work item that arrives without a `secret` for a session with stores **fails** rather than running memory-less. |
| Delete propagation | `memory_sync_deletions` / `memorySyncDeletions` / `MemorySyncDeletions` | `"enabled"` (default - deletes from the store once a later sync confirms the file is still gone), `"log_only"` (same checks, only logs what it would delete - use to audit before trusting `enabled`), `"disabled"` (never deletes from the store). Go: `environments.MemorySyncDeletionsEnabled` (zero value) / `LogOnly` / `Disabled`. Uploads/downloads are unaffected. |

For example, sync every 10 s and only *log* would-be deletes: Python `EnvironmentWorker(client, environment_id=..., environment_key=..., workdir="/workspace", memory_sync_interval=10, memory_sync_deletions="log_only")`; TypeScript `new EnvironmentWorker({ client, environmentId, environmentKey, workdir: "/workspace", memorySyncIntervalMs: 10_000, memorySyncDeletions: "log_only" })`; Go `environments.EnvironmentWorkerOptions{..., MemorySyncInterval: 10 * time.Second, MemorySyncDeletions: environments.MemorySyncDeletionsLogOnly}`.

**Read-only stores and conflicts.** For `access: "read_only"`, `write`/`edit` refuse changes under the directory (the only memory errors that reach the agent, as tool errors) and nothing uploads; the memory-store endpoints also reject writes made with the session's `secret`. `bash` edits aren't blocked locally - they never sync and the next remote change overwrites them. Conflicts resolve **in favor of the store**: if the agent changes a file that also changed remotely since the last sync, the worker keeps the store's version at the next sync, overwrites the local file, and logs a warning - `write`/`edit` still succeed and no error reaches the agent; it can re-read and re-apply.

**Troubleshooting.** Mount and background-sync failures are *logged*, not reported to the session. If a store can't be mounted at claim time the worker fails the work item - the session emits no error event and sits `idle` (`requires_action` stop reason).

| Log line / symptom | Cause | Fix |
|---|---|---|
| `the work item carried no sessions token` (Go: `ErrSessionMemoryNoToken`), work item fails | The per-session `secret` didn't reach the worker - memory on self-hosted isn't enabled for your org, or your spawn script didn't forward it | Forward `ANTHROPIC_WORK_SECRET` into the sandbox. If the in-process worker (poll + run in one process) still logs this, contact support |
| `something already exists at the memory store's path` | Leftover directory from a killed worker | Remove the named directory (unsynced edits are lost) |
| `cannot create the memory store's folder` + `the worker host must make this mount path writable` | Worker user can't create dirs under `/mnt/memory` | `mkdir -p /mnt/memory && chown <worker-user> /mnt/memory` |
| Session `idle` with `requires_action`, no error event, shortly after a claim | Worker failed the work item on a mount error above | Fix the host, then send `user.interrupt` - the work is re-queued and the next claim retries the mount |

## Monitoring & control

**Tracing tool calls (OpenTelemetry).** The API emits no tool spans for tools your sandbox runs; the SDK environment worker (Python, TypeScript, Go) emits them in its own process under one `anthropic.environment.work` span per work item, once a tracer provider is registered there and the sandbox can reach your backend. Setup and span attributes: `shared/opentelemetry.md` -> Tracing a Managed Agents self-hosted sandbox.

These are **control-plane** calls - authenticate with `x-api-key` (not the environment key); `managed-agents-2026-04-01` beta header. **Call them from outside the worker host** - setting `ANTHROPIC_API_KEY` on the worker host exposes an organization-scoped credential to agent tool calls.

| SDK (`client.beta.environments.work.*`) | REST | CLI | Returns |
|---|---|---|---|
| `stats(environment_id)` | `GET /v1/environments/{id}/work/stats` | `ant beta:environments:work stats` | `{type:"work_queue_stats", depth, pending, oldest_queued_at, workers_polling}` |
| `stop(work_id, environment_id=)` | `POST /v1/environments/{id}/work/{work_id}/stop` | `ant beta:environments:work stop` | `work.state` |

## What changes vs `cloud`

| Concern | `cloud` | `self_hosted` |
|---|---|---|
| Container lifecycle, hardening, networking | Anthropic | **You** - run non-root, read-only rootfs, drop caps; egress is whatever your VPC/firewall allows - except `web_search` / `web_fetch`, which run on Anthropic's servers either way (turn them off or restrict them per tool with `allowed_domains` / `blocked_domains`) |
| `file` / `github_repository` resource mounting | Anthropic mounts into the container | **You** - pass pointers via `sessions.create(metadata={...})` and have your orchestrator fetch/clone before dispatch |
| `memory_store` resources | Mounted by Anthropic at `/mnt/memory/<name>/` (live FUSE mount) | **Supported via the SDK worker** (Python / TypeScript / Go `EnvironmentWorker`), which downloads each store to `/mnt/memory/<store-name>/` and syncs on an interval - see § Memory stores. Not mounted by the `ant` CLI worker; not available in the C#, Java, PHP, Ruby, or Rust SDKs. `memory_store` is the **only** resource type self-hosted environments accept - `file` / `github_repository` are still rejected with the 400 message "Environment env_... is a self-hosted environment. `resources` are not supported with self-hosted environments." (deployments targeting a self-hosted environment follow the same rule; the Console deployment form doesn't offer memory stores for them - use the API/SDK). |
| Vault `environment_variable` credentials | Supported (substituted at Anthropic-managed egress) | **Not yet supported** - egress is yours, so there's nowhere to substitute the secret. Use MCP credentials or a host-side custom tool (`shared/managed-agents-client-patterns.md` Pattern 9) |
| Built-in tools | Via `agent_toolset_20260401` | Supplied by your worker (`EnvironmentWorker` default / `beta_agent_toolset(env)` / `ant` CLI fixed set) |
| Skills download | Automatic | `EnvironmentWorker` / `AgentToolContext` fetch into `{workdir}/skills/` (needs `client` + `session_id`) |
| Claude Platform on AWS | Supported | Supported - the worker authenticates with AWS IAM (SigV4) or an AWS-Console-generated API key (Console-generated environment keys don't work against the AWS endpoint); attach the `AnthropicSelfHostedEnvironmentAccess` managed policy to the worker's principal. **Memory stores cannot be attached** to sessions on self-hosted environments there (rejected at session create); cloud environments attach them as usual. |
| Claude Models on Google Cloud (Anthropic managed) | Supported | Supported, with a worker you write yourself: the pre-built workers (`ant beta:worker` and the Python, TypeScript and Go SDK helpers) don't support this platform, so call the Environments Work endpoints (`https://platform.claude.com/docs/en/api/beta/environments/work.md`) directly. The worker authenticates with Google Cloud credentials and needs `roles/claude.user` on the project (`roles/claude.admin` also works but adds organization-level access). The role covers every workspace in the project, so give each team that needs separate access its own project, which also means its own Anthropic organization. Console-generated environment keys don't work. **Memory stores aren't supported** on sessions on self-hosted environments there; cloud environments attach them as usual. |
| SDK worker helpers | All SDKs | **Python, TypeScript, Go only** (`EnvironmentWorker` / poller not in Java, Ruby, PHP, C#, or Rust) - use one of those three or the `ant` CLI, except on Claude Models on Google Cloud (Anthropic managed) (row above) |

## Credentials

| Credential | Format | Scope |
|---|---|---|
| `ANTHROPIC_ENVIRONMENT_KEY` | `sk-ant-oat01-...` | One environment's work queue. Generate in Console ("Generate environment key"). Pass as `auth_token=` / `authToken` on the client **and** as `environment_key=` / `environmentKey` on `EnvironmentWorker`. Store in a secrets manager; rotate on exposure. |
| `ANTHROPIC_WEBHOOK_SIGNING_KEY` | `whsec_...` | Webhook signature verification (if using webhook-driven wake). The SDK reads this env var automatically for `client.beta.webhooks.unwrap()`. |
| Work-item `secret` (`ANTHROPIC_WORK_SECRET`) | per-session, issued by Anthropic on the claimed work item | Posts that session's events and reads/writes the memory stores attached to it. You don't generate it; the in-process worker picks it up from the work item, and in the sandbox-per-session pattern you forward it into the sandbox yourself (or pass `work_secret=` / `workSecret` / `WorkSecret` explicitly). Pass it only into the sandbox serving that session, never in images, shared volumes, or logs. |

## Security - what you own

Container hardening; egress restriction for the sandbox (there is no default; the server-side `web_search` / `web_fetch` are governed by the agent toolset (`enabled`, `allowed_domains` / `blocked_domains`) and by the organization's web settings on the Console's Capabilities page); `ANTHROPIC_ENVIRONMENT_KEY` custody and rotation; one workspace + environment per trust boundary when running untrusted code; least-privilege for the tool process; log retention and redaction. **Anthropic cannot**: fast-revoke a leaked environment key, verify your image or supply chain, sandbox tool execution inside your container, or enforce retention after tool output reaches your infrastructure. **Memory stores** stay hosted by Anthropic (with version history), but the working copy under `/mnt/memory/` is yours for the session's duration: the worker deletes it on teardown, a killed worker leaves it behind, and permissions/isolation between sessions sharing a filesystem are your responsibility. A `read_only` store is protected from *upload*, not from local modification - `bash` can still change the local copy (later tool calls in that session read the changed copy until the store next changes that memory); disable `bash` or mount the path read-only if the agent must not alter even its local view. See the Self-Hosted Sandboxes Security page in `shared/live-sources.md` for the full checklist.
