# Managed Agents - Tools & Skills

## Tools

### Server tools vs client tools

| Type | Who runs it | How it works |
|---|---|---|
| **Prebuilt Claude Agent tools** (`agent_toolset_20260401`) | Anthropic, on the session's container (for `cloud` envs; for `self_hosted`, **your** worker supplies and runs the file/bash tools - see `shared/managed-agents-self-hosted-sandboxes.md`). `web_search` / `web_fetch` always run on Anthropic's servers, in both environment types. | File ops, bash, web search, etc. Enable all at once or configure individually with `enabled: true/false`; restrict the web tools with `allowed_domains` / `blocked_domains`. |
| **MCP tools** (`mcp_toolset`) | Anthropic's orchestration layer | Capabilities exposed by connected MCP servers. Grant access per-server via the toolset. |
| **Custom tools** | **You** - your application handles the call and returns results | Agent emits a `agent.custom_tool_use` event. You read its `evaluated_permission` and, if the call is allowed, run the tool and send back a `user.custom_tool_result` event (§ Custom Tools). |

**Recommendation:** Enable the prebuilt tools via `agent_toolset_20260401` with `web_fetch` and `web_search` disabled and `auto` as the toolset's permission policy, and turn a web tool on only when the job needs it.

**Versioning:** The toolset is a versioned, static resource. When underlying tools change, a new toolset version is created (hence `_20260401`) so you always know exactly what you're getting.

### Agent Toolset

The `agent_toolset_20260401` provides these built-in tools:

| Tool                   | Description                              |
| ---------------------- | ---------------------------------------- |
| `bash` | Execute bash commands in a shell session |
| `read` | Read a file from the local filesystem, including text, images, PDFs, and Jupyter notebooks |
| `write` | Write a file to the local filesystem |
| `edit` | Perform string replacement in a file |
| `glob` | Fast file pattern matching using glob patterns |
| `grep` | Text search using regex patterns |
| `web_fetch` | Fetch content from a URL |
| `web_search` | Search the web for information |

**Start with the web tools off.** A bare `{ "type": "agent_toolset_20260401" }` enables all eight, and of the environment's `networking` choices only `limited` restricts the two web tools (§ Web search & web fetch settings). List both in `configs` explicitly, as in the example below, and set `enabled: true` only on the ones the job needs (`web_search` to find pages, `web_fetch` to read a URL), with the sites in `allowed_domains` when they are known in advance, and under `limited` networking in the environment's `allowed_hosts` too.

### Per-Tool Configuration

Override defaults for individual tools. This example enables everything except the web tools and sets the `auto` permission policy (§ Permission Policies):

```json
{
  "tools": [
    {
      "type": "agent_toolset_20260401",
      "default_config": { "enabled": true, "permission_policy": { "type": "auto" } },
      "configs": [
        { "name": "web_fetch", "enabled": false },
        { "name": "web_search", "enabled": false }
      ]
    }
  ]
}
```

| Field | Required | Description |
|---|---|---|
| `type` | Yes | `"agent_toolset_20260401"` |
| `default_config` | No | Applied to all tools. `{ "enabled": bool, "permission_policy": {...} }` |
| `configs` | No | Per-tool overrides: `[{ "name": "...", "type": "...", "enabled": bool, "permission_policy": {...} }]`. `name` identifies the tool (values from the table above); `type` is optional in requests (same value as `name`; the server infers it) and always present in responses. `web_search` / `web_fetch` entries also accept web settings - see § Web search & web fetch settings below. |

> **Typed SDKs:** each `configs` entry is a member of a union with one member per built-in tool (eight: `BetaManagedAgentsWebFetchToolConfigParams`, `...WebSearchToolConfigParams`, `...BashToolConfigParams`, ...), discriminated by `type`. Python/TypeScript/Ruby dicts and hashes with just `name` + `enabled` + `permission_policy` are unchanged. In Go, Java, C#, and PHP, `configs` is the union itself - build each entry from its per-tool type (Go: `BetaManagedAgentsAgentToolConfigParamsUnion{OfWebFetch: &anthropic.BetaManagedAgentsWebFetchToolConfigParams{...}}` - the arms are `OfBash` / `OfRead` / `OfWrite` / `OfEdit` / `OfGlob` / `OfGrep` / `OfWebFetch` / `OfWebSearch`; Java: `.addConfig(BetaManagedAgentsWebFetchToolConfigParams.builder()...build())`; C#: `new BetaManagedAgentsWebFetchToolConfigParams { Enabled = false }`; PHP: `BetaManagedAgentsWebFetchToolConfigParams::with(enabled: false)`). Code written against an SDK where all tools shared one config type must update how it constructs entries.

### Permission Policies

Control whether a tool's calls run automatically, wait for your approval, or are each evaluated by the server. Applies to the agent toolset, MCP toolsets, and custom tools. Your application executes a custom tool, so it has to act on the outcome itself: § Custom Tools.

| Policy | Behavior |
|---|---|
| `always_allow` | Tool executes automatically (a custom tool's call goes to your application, marked `allow`). Default for the agent toolset and for custom tools. |
| `always_ask` | Session emits `session.status_idle` (`stop_reason.type: requires_action`) and pauses until you send a `user.tool_confirmation` event. Default for MCP toolsets. |
| `auto` | The server evaluates each call (tool + input + session content so far) and **runs it, denies it, or pauses for your approval**. Neither toolset kind defaults to `auto` - set it explicitly; recommended for the agent toolset (for custom tools, see § Custom Tools). Leave an `mcp_toolset` at its `always_ask` default unless the user asks for fewer approvals: there `auto` lets calls to a third-party service run with no one reviewing them. See § `auto` below. |

```json
{
  "type": "agent_toolset_20260401",
  "default_config": {
    "enabled": true,
    "permission_policy": { "type": "auto" }
  },
  "configs": [
    { "name": "bash", "permission_policy": { "type": "always_ask" } },
    { "name": "web_fetch", "enabled": false },
    { "name": "web_search", "enabled": false }
  ]
}
```

**Responding to `always_ask`** (and to `auto` calls that pause): send a `user.tool_confirmation` event with `tool_use_id` set to the **event ID** (`sevt_...`, not a `toolu_` ID) of the triggering `agent.tool_use` / `agent.mcp_tool_use` / `agent.custom_tool_use` event. Several confirmations can go in one `events` request:

```json
{ "type": "user.tool_confirmation", "tool_use_id": "sevt_abc123", "result": "allow" }
{ "type": "user.tool_confirmation", "tool_use_id": "sevt_def456", "result": "deny", "deny_message": "Read .env.example instead" }
```

The optional `deny_message` on a deny is delivered to the agent as the rejected tool result so it can adjust its approach. A `user.tool_confirmation` for an event whose `evaluated_permission` is not `"ask"` is rejected with a 400 - that includes calls the server denied under `auto`; your client cannot override them. With async tools, only the call that asks for confirmation waits, and `session.status_idle` might not come (`shared/managed-agents-async-tools.md`).

#### `auto` - let the server evaluate each call

Set `{"type": "auto"}` anywhere a `permission_policy` is accepted: a toolset's `default_config` or an individual `configs` entry, on the agent toolset or an `mcp_toolset`, or a custom tool. Because the evaluation considers the call's input and the session's content up to that point, two calls to the same tool can be treated differently. Each call has exactly one of three outcomes:

| Outcome | What happens |
|---|---|
| **Runs** | Server determined the call is safe - executes as under `always_allow`, without reaching your client (a custom tool's call reaches it marked `allow`). |
| **Denied** | Server evaluated the call as high-risk - the tool does not run. The agent receives an error tool result (`Permission to use {tool_name} has been denied.`, `is_error: true`), the session **keeps running**, and your client cannot override the denial. |
| **Pauses** | Server reached no determination - the session pauses exactly as under `always_ask`; respond with `user.tool_confirmation`. |

```json
{
  "name": "Ops Agent",
  "model": "claude-opus-5-6",
  "mcp_servers": [{ "type": "url", "name": "github", "url": "https://mcp.example.com/github" }],
  "tools": [
    {
      "type": "agent_toolset_20260401",
      "default_config": { "permission_policy": { "type": "auto" } },
      "configs": [
        { "name": "bash", "permission_policy": { "type": "always_ask" } },
        { "name": "web_fetch", "enabled": false },
        { "name": "web_search", "enabled": false }
      ]
    },
    {
      "type": "mcp_toolset",
      "mcp_server_name": "github",
      "default_config": { "permission_policy": { "type": "auto" } }
    }
  ]
}
```

Pass the same shape as an untyped dict / object literal / hash in Python, TypeScript, and Ruby. The typed SDKs have a type for the policy (Go 1.72.0+: `OfAuto: &anthropic.BetaManagedAgentsAutoPolicyParam{}` in the `PermissionPolicy` union; Java 2.63.0+: `.permissionPolicy(BetaManagedAgentsAutoPolicy.builder().build())`; PHP 0.48.0+: `permissionPolicy: BetaManagedAgentsAutoPolicy::with()`; C# 12.48.0+: `PermissionPolicy = new BetaManagedAgentsAutoPolicy()`) - on an older release, upgrade or build the request via cURL / `ant`. Python and TypeScript also only type-check `{"type": "auto"}` from the release that adds it (the wire API accepts it regardless).

**What the evaluation trusts.** The server treats session content as material to assess, not instructions to follow. Text you post in `user.message` events or in the description of a `user.define_outcome` event, including end-user text you relay there, counts as *your intent* and can lead the server to allow a call it would otherwise deny - though some calls are evaluated as high-risk regardless. A tool result, a fetched webpage, an MCP server's response, or a message between session threads doesn't count as your intent, but the server can read it, and text in it can influence a decision, even toward allowing a call. If you relay untrusted end-user input in either one, the server reads it as your intent too and it can get a call allowed - put `always_ask` on the tools you would not let that end user run without review.

> **`auto` is not a human checkpoint.** A call the server determines to be safe runs before any person sees it, and its effects may not be reversible. If a person must review a tool's calls before they run, use `always_ask` on that tool.

#### `evaluated_permission` and `evaluation` - see how each call was evaluated

Under **any** policy, each `agent.tool_use`, `agent.mcp_tool_use`, and `agent.custom_tool_use` event carries `evaluated_permission` (`"allow" | "ask" | "deny"`; absent on some `agent.custom_tool_use` events: § Custom Tools) - the outcome of the permission check. Most events also carry an `evaluation` object whose `type` names the policy that produced the outcome; under `auto` it adds the server's determination and, for `ask` / `deny`, a `reason_code`:

```json
{
  "type": "agent.tool_use",
  "id": "sevt_01pqr...",
  "name": "bash",
  "input": { "command": "rm -rf /workspace/reports" },
  "evaluated_permission": "deny",
  "evaluation": {
    "type": "auto",
    "evaluated_permission": { "type": "deny", "reason_code": "high_risk" }
  },
  "processed_at": "2026-03-25T14:05:12Z"
}
```

| `evaluation` | Top-level `evaluated_permission` | Meaning |
|---|---|---|
| `{"type": "always_allow"}` | `"allow"` | Resolved policy is `always_allow`; the call ran. |
| `{"type": "always_ask"}` | `"ask"` | Resolved policy is `always_ask`; paused for your approval. |
| `{"type": "auto", "evaluated_permission": {"type": "allow"}}` | `"allow"` | Server determined the call safe; it ran. |
| `{"type": "auto", "evaluated_permission": {"type": "ask", "reason_code": "indeterminate"}}` | `"ask"` | Server reached no determination; paused for your approval. |
| `{"type": "auto", "evaluated_permission": {"type": "deny", "reason_code": "high_risk"}}` | `"deny"` | Server evaluated the call as high-risk and denied it. |
| `{"type": "auto", "evaluated_permission": {"type": "deny", "reason_code": "indeterminate"}}` | `"deny"` | Server reached no determination and did not hold the call for approval, for example because the organization is out of credits or at a spend limit. |

- On the `auto` form the nested `evaluated_permission.type` always equals the event's top-level `evaluated_permission`.
- `reason_code` is for your client to branch on and keep in audit records - not text to show end users.
- `evaluation` is **absent** when the agent names a tool that isn't enabled in the session (server denies without evaluating any policy: `evaluated_permission: "deny"`, no `evaluation`) and on events recorded before the field existed (read those as `always_allow` for `"allow"`, `always_ask` for `"ask"`).
- Write your client to tolerate an `evaluation.type` or `reason_code` it doesn't recognize.
- On `agent.custom_tool_use`, `"allow"` means that the call is yours to run, not that it ran: § Custom Tools.

To enable only specific tools, flip the default off and opt-in per tool:

```json
{
  "tools": [
    {
      "type": "agent_toolset_20260401",
      "default_config": { "enabled": false, "permission_policy": { "type": "auto" } },
      "configs": [
        { "name": "bash", "enabled": true },
        { "name": "read", "enabled": true }
      ]
    }
  ]
}
```

### Web search & web fetch settings (domain filters)

`web_search` and `web_fetch` run on Anthropic's servers regardless of environment type. With `limited` networking, `allowed_hosts` also applies to them: `web_fetch` returns an error result for a URL on a host that `allowed_hosts` does not match, `web_search` omits results from such hosts, and when `allowed_hosts` lists no hosts neither returns a page or a search result. A host added to `allowed_hosts` for these tools is also open to the sandbox. `unrestricted` networking and self-hosted environments do not limit them (see `shared/managed-agents-environments.md` -> Networking). To control what they can reach whatever the environment, set `allowed_domains` (only these hosts) **or** `blocked_domains` (never these hosts) - never both on one entry - on the tool's `configs` entry. Each tool carries its own list.

The organization's web search and web fetch settings on the Console's **Capabilities** page (`https://platform.claude.com/settings/capabilities`) also apply in sessions: if an admin turns a tool off, its calls return an error result to the agent and the session continues. With organization domain restrictions set, `web_search` returns only results that both the organization's list and the tool's own list allow, and `web_fetch` returns an error result for a URL, or any URL a redirect leads to, that either list excludes. The Web Search & Fetch Restrictions page in `shared/live-sources.md` has the full rules.

```json
{
  "type": "agent_toolset_20260401",
  "default_config": { "permission_policy": { "type": "auto" } },
  "configs": [
    {
      "type": "web_search",
      "name": "web_search",
      "enabled": true,
      "allowed_domains": ["docs.example.com", "arxiv.org"],
      "user_location": { "type": "approximate", "country": "US", "timezone": "America/Los_Angeles" }
    },
    {
      "type": "web_fetch",
      "name": "web_fetch",
      "enabled": true,
      "blocked_domains": ["ads.example.com"],
      "max_content_tokens": 50000
    }
  ]
}
```

| Setting | Applies to | Description |
|---|---|---|
| `allowed_domains` | `web_search`, `web_fetch` | The only hosts the tool can reach. Mutually exclusive with `blocked_domains` on the same entry. |
| `blocked_domains` | `web_search`, `web_fetch` | Hosts the tool cannot reach. |
| `max_content_tokens` | `web_fetch` | Positive integer cap on fetched *text* content entering context (binary content such as PDFs is not capped). |
| `user_location` | `web_search` | `{ "type": "approximate", city?, region?, country? (2-letter uppercase ISO 3166-1), timezone? (IANA) }` - at least one of the optional fields. |

**Run-time behavior:** a `web_fetch` call outside its list returns an error result to the agent (`is_error: true` on `agent.tool_result`, content names `url_not_allowed`); `web_search` silently omits results outside its list. In the Console, the agent form has allow/block-list controls for the web tools; `user_location` and `max_content_tokens` are set in the agent's **Raw** view.

**Domain list rules** (violations -> 400 `invalid_request_error` on agent create/update and on session create/update that supplies `tools`; messages name the list and zero-based index, e.g. `allowed_domains.0: IP addresses are not supported...`):

- 1-64 domains per list, each 1-255 chars. Empty list is rejected - omit the field or send `null` for "no restriction". Duplicates within a list are rejected.
- Plain hostname only: `example.com`, not `https://example.com`, `example.com:443`, or `*.example.com`. Case-insensitive; a single trailing `/` is ignored.
- A listed domain covers itself **and its subdomains** (`example.com` covers `docs.example.com`; `docs.example.com` does not cover `example.com` or `api.example.com`). `www.` is an ordinary subdomain - list the bare domain to cover both.
- Rejected: IP addresses in any form; bare TLDs/registry suffixes (`com`, `co.uk`); single-label names (`intranet`); `localhost` and hosts ending in `.localhost`, `.local`, `.internal`, `.localdomain`, `.invalid`; non-ASCII (use `xn--` Punycode).
- `web_fetch` domains cannot carry a path. `web_search` domains may carry a path suffix (`example.com/blog`, no spaces / `?` / `#` / `$ , | ^ !`), but the provider matches it as a URL pattern - prefer plain hostnames.
- Provider-dependent rejections at the same time: a domain Anthropic's crawler may not access, an unsupported `user_location.country` (message ends `not a country the search provider supports`), an invalid IANA `timezone`.

The session re-checks the config when it first initializes the tool; if a previously accepted setting is no longer valid it emits `session.error` and goes `idle` without retrying. Fix via a session tools update (`shared/managed-agents-core.md` -> Updating the agent configuration mid-session), update the agent too so new sessions get the fix, then send a new `user.message`.

**Multiagent layering** (see `shared/managed-agents-multiagent.md`): every list on the path to a thread applies at once - a roster agent is bound by its own lists, by those of every agent that called it, and by the coordinator's *current* lists. Allow-lists intersect and block-lists union, so a roster agent can narrow but never widen. Disjoint allow-lists leave the tool available but every call fails `url_not_allowed` (the tool description tells the model) - keep roster allow-lists inside the coordinator's. `max_content_tokens` and `user_location` are **not** combined: own value -> caller's -> coordinator's. `{"type": "self"}` entries follow the coordinator. The outcome grader (`shared/managed-agents-outcomes.md`) runs without the web tools. Updating an idle session's tools changes the coordinator's lists for every thread from its next turn; a roster agent's own lists stay as defined at session create.

**vs. the Messages API web search / web fetch server tools:** same `allowed_domains` / `blocked_domains` vocabulary, but 64-entry cap, no path on `web_fetch` domains, and no `max_uses`, `citations`, or `cache_control`. If migrating from Messages API, these move from per-request to once-on-the-agent.

### Custom Tools (Client-Side)

Custom tools are executed by **your application**, not Anthropic. The flow:

1. The session emits an `agent.custom_tool_use` event with the tool's inputs.
2. Check its `evaluated_permission`. If it's `ask`, send a `user.tool_confirmation`. Run the tool only if it's `allow`, or after your approval in the `ask` case, and send a `user.custom_tool_result`. Don't run a denied call or send a result for it. On Amazon Bedrock and on a self-hosted Claude Managed Agents server, set `permission_policy` on at least one custom tool of the agent. Otherwise, its `agent.custom_tool_use` events have no `evaluated_permission`.
3. Once every blocking call is resolved, the session continues (with async tools it can stay `running` meanwhile: `shared/managed-agents-async-tools.md`).

**Permission policy.** A custom tool takes its own `permission_policy`, beside `input_schema`: `always_allow` (the default), `always_ask`, or `auto` (§ Permission Policies). **Recommendation:** set `auto` on each new custom tool whose client follows step 2, and `always_ask` where a person must approve, where you can't undo the tool's effects, or where relayed end-user text alone should not make it run. `auto` relies on the tool's name and description, so describe what the tool changes. Leave an existing tool's policy as it is unless the user asks.

- **After an approval**, send the `user.tool_confirmation`, then run the tool and send its `user.custom_tool_result`. A client that does only this still runs a call that an interrupt closed while someone was approving it. For a client that real users depend on, run the tool only once the server echoes your `allow` on the stream, as the reference loop does: a closed call's confirmation still returns 200, but gets no echo. The echo can wait for the turn's earlier calls, so answer those without waiting for it. In `events.list()`, count a confirmation only if it has a `processed_at`. Skip any call that closed before you ran it: a result that you didn't send, or the end of its thread, shows that.
- **When you reconnect to a paused session**, `stop_reason.event_ids` on the latest `session.status_idle` lists the calls to answer. A call you already approved still shows `ask`, so check the session's events for your confirmation and send only its result. Skip a call if its thread has terminated or already shows a result that you didn't send. With async tools, the latest idle might not list a waiting call (`shared/managed-agents-async-tools.md`).
- **SDK runners.** Before you set `auto` or `always_ask` on a tool that the SDKs' session tool runner or environment worker serves, move to the latest SDK: an older one can run every call, even a denied one. The latest holds an `ask` until your code sends its `user.tool_confirmation`. The new fields' types need that release too.
- **Updates replace `tools`.** An update that sends a custom tool without its `permission_policy` silently resets it to the default, so send it again. To tell whether an agent needs an update, compare only the fields that you set: a read can hold fields and defaults that you never sent.

**In Python, TypeScript and Go, the SDK's session tool runner can run the calls for you** (`{lang}/managed-agents/README.md`). It skips denied and closed calls, serves subagents, reconnects and retries its sends.

- Your own event loop still allows or denies each `ask`, which `auto` can return too.
- Give it every custom tool that this client answers. On a cloud environment, never give it the agent toolset: the sandbox's commands would also run on your machine.
- A call gets 325 seconds (Go's `ToolTimeout` changes that). Calls run one at a time, so with async tools or subagents raise `max_concurrent_calls` if your tools can overlap.
- It acts on a call's first confirmation, whoever sent it, so keep API credentials out of the agent's reach, or it can approve its own call (`shared/managed-agents-async-tools.md` -> Scripts can answer calls too). A tool that was running when the process died runs again, so make your tools safe to repeat.

For a client that real users depend on, use the runner if no call needs approval. With approvals (`auto` or `always_ask`), for longer calls, or in another language, start from "Reference: Custom Tool Loop" in `python/managed-agents/README.md` or `typescript/managed-agents/README.md`. For a session that starts workflow runs, use `shared/managed-agents-multiagent.md` -> "A loop that follows runs".

A custom tool's name can't start with `mcp__` or `ant__` or match a built-in agent tool's name (400); an agent that already stores an `ant__` tool accepts only an update that sends `tools` without it, and a new session that would run with such a tool is refused (400).

```json
{
  "tools": [
    {
      "type": "custom",
      "name": "get_weather",
      "description": "Fetch current weather for a city.",
      "input_schema": {
        "type": "object",
        "properties": {
          "city": { "type": "string", "description": "City name" }
        },
        "required": ["city"]
      },
      "permission_policy": { "type": "auto" }
    }
  ]
}
```

### MCP Servers

MCP (Model Context Protocol) servers expose standardized third-party capabilities (e.g. Asana, GitHub, Linear). **Configuration is split across agent and vault:**

1. **Agent creation** declares which servers to connect to (`type`, `name`, `url` - no auth). The agent's `mcp_servers` array has no auth field.
2. **Vault** stores the OAuth credentials. Attach via `vault_ids` on session create.

This keeps secrets out of reusable agent definitions. Each vault credential is tied to one MCP server URL; Anthropic matches credentials to servers by URL.

**Agent side - declare servers (no auth):**

| Field | Required | Description |
|---|---|---|
| `type` | Yes | `"url"` |
| `name` | Yes | Unique name - referenced by `mcp_toolset.mcp_server_name` |
| `url` | Yes | The MCP server's endpoint URL (Streamable HTTP transport) |

```json
{
  "mcp_servers": [
    { "type": "url", "name": "linear", "url": "https://mcp.linear.app/mcp" }
  ],
  "tools": [
    { "type": "mcp_toolset", "mcp_server_name": "linear" }
  ]
}
```

**Session side - attach vault:**

```json
{
  "agent": "agent_abc123",
  "environment_id": "env_abc123",
  "vault_ids": ["vlt_abc123"]
}
```

> Tip: **Per-tool enablement:** `mcp_toolset` accepts `default_config: {enabled: false}` + `configs: [{name, enabled: true}]` for an allowlist pattern. MCP `configs` entries take **only** `name` (the bare tool name as the server reports it), `enabled`, and `permission_policy` - no `type` field and none of the web settings that `web_search` / `web_fetch` accept in the agent toolset.

> Tip: **Changing tools/MCP servers on a running session:** `sessions.update()` can replace `agent.tools` and `agent.mcp_servers` while the session is `idle` - a session-local override that doesn't touch the agent object. `vault_ids` is create-only. See `shared/managed-agents-core.md` -> Updating the agent configuration mid-session.

**Large tool outputs.** If a tool returns more than **100,000 characters (roughly 25,000 tokens)**, the output is automatically offloaded to a file in the sandbox - the agent receives a truncated preview plus the file path and can `read` the full content. No configuration required. The threshold is in *characters*, not tokens, and applies to built-in agent tools as well as MCP tools.

**Invalid vault credentials don't block session creation.** If a vault credential is invalid for a declared MCP server, the session still creates successfully; a `session.error` event describes the MCP auth failure, and auth retries on the next `session.status_idle` -> `session.status_running` transition.

> Warning: **MCP auth tokens != REST API tokens.** Hosted MCP servers (`mcp.notion.com`, `mcp.linear.app`, etc.) typically require **OAuth bearer tokens**, not the service's native API keys. A Notion `ntn_` integration token authenticates against Notion's REST API but will **not** work as a vault credential for the Notion MCP server. These are different auth systems.

### Vaults - the credential store

**Vaults** store credentials that Anthropic manages on your behalf. Two credential categories:

- **MCP credentials** (`mcp_oauth`, `static_bearer`) - keyed by `mcp_server_url`. When the agent connects to a server at that URL, the token is injected automatically. **Matching is normalized, not byte-exact:** scheme and host are lowercased, and default ports and trailing slashes are stripped, so host casing, an explicit default port, or a trailing slash won't break the match. A different path, subdomain, or *non-default* port will. If nothing matches, the connection is attempted unauthenticated. `mcp_oauth` tokens are auto-refreshed via the standard OAuth 2.0 `refresh_token` grant. This is the only way to authenticate MCP servers.
- **Environment variables** (`environment_variable`) - keyed by `secret_name` (the env var name). The sandbox sees only an **opaque placeholder**; the real secret is substituted into the outbound request **at egress**. Use this for any service that authenticates through an environment variable: CLIs, SDKs, or direct `curl` calls from the `bash` tool, as long as the client sends the secret verbatim in the request (see the caveats below).

Secret fields you supply (`token`, `access_token`, `refresh_token`, `client_secret`, `secret_value`) are write-only - never returned in API responses.

#### Credentials and the sandbox

Vaults store credentials; those credentials **are never placed in the sandbox**. This is a deliberate security boundary - code running in the sandbox (including anything the agent writes) cannot read a vaulted credential, even under prompt injection, unless a service sends it back (an endpoint that echoes request headers, for example: responses reach the sandbox unredacted, so allow only hosts you trust). Instead, credentials are injected by Anthropic-side proxies **after** a request leaves the sandbox:

- **MCP tool calls** are routed through an Anthropic-side proxy that fetches the credential from the vault and adds it to the outbound request.
- **Git operations on attached GitHub repositories** (`git pull`, `git push`, GitHub REST calls) are routed through a git proxy that injects the `github_repository` resource's `authorization_token` the same way.
- **Environment-variable credentials** appear in the sandbox as an opaque placeholder; the real value replaces the placeholder at egress, on requests to the credential's allowed hosts only. Substitution covers request **headers and body only** - a secret embedded in the **URL path** is never substituted, so path-secret endpoints (e.g. Slack incoming-webhook URLs) can't be vaulted; use header-based auth instead (for Slack: a bot token in `Authorization` via `chat.postMessage`).

**When vault credentials don't fit** (e.g. self-hosted sandboxes - `environment_variable` is not yet supported there), **register a custom tool:** the agent emits an allowed `agent.custom_tool_use`, your orchestrator (which already holds the credential) executes the call and returns `user.custom_tool_result` over the same authenticated event stream. No public endpoint is exposed; the sandbox never sees the secret. See `shared/managed-agents-client-patterns.md` -> Pattern 9.

**Do not put API keys in the system prompt or user messages as a workaround** - they persist in the session's event history.

> Formerly known internally as TATs (Tool/Tenant Access Tokens).

**Flow:**

1. Create a vault (`client.beta.vaults.create(...)`) - one per tenant/user, or one shared, depending on your model
2. Add credentials to it (`client.beta.vaults.credentials.create(...)`) - MCP credentials are keyed by MCP server URL; environment-variable credentials by `secret_name`
3. Reference the vault on session create via `vault_ids: ["vlt_..."]`
4. Anthropic auto-refreshes OAuth tokens before they expire and substitutes secrets at runtime

**MCP OAuth credential shape**:

```json
{
  "display_name": "Notion (workspace-foo)",
  "auth": {
    "type": "mcp_oauth",
    "mcp_server_url": "https://mcp.notion.com/mcp",
    "access_token": "<current access token>",
    "expires_at": "2026-04-02T14:00:00Z",
    "refresh": {
      "refresh_token": "<refresh token>",
      "client_id": "<your OAuth client_id>",
      "token_endpoint": "https://api.notion.com/v1/oauth/token",
      "token_endpoint_auth": { "type": "none" }
    }
  }
}
```

The `refresh` block is what enables auto-refresh - `token_endpoint` is where Anthropic posts the `refresh_token` grant. `token_endpoint_auth` is a discriminated union:

| `type` | Shape | Use when |
|---|---|---|
| `"none"` | `{type: "none"}` | Public OAuth client (no secret) |
| `"client_secret_basic"` | `{type: "client_secret_basic", client_secret: "..."}` | Confidential client, secret via HTTP Basic auth |
| `"client_secret_post"` | `{type: "client_secret_post", client_secret: "..."}` | Confidential client, secret in request body |

Omit `refresh` entirely if you only have an access token with no refresh capability - it'll work until it expires, then the agent loses access.

> Tip: **Getting an OAuth token.** How you obtain the initial access and refresh tokens depends on the MCP server - consult its documentation. Once you have them, store them in a vault credential using the shape above; Anthropic auto-refreshes via the `refresh.token_endpoint` from there.

**Environment-variable credential shape**:

```json
{
  "display_name": "Notion API key for sandbox",
  "auth": {
    "type": "environment_variable",
    "secret_name": "NOTION_API_KEY",
    "secret_value": "ntn_your-secret-here",
    "networking": {
      "type": "limited",
      "allowed_hosts": ["api.notion.com"]
    },
    "injection_location": { "header": true, "body": false }
  }
}
```

`networking.allowed_hosts` controls which outbound hosts the secret can be substituted for - `{"type": "limited", "allowed_hosts": [...]}` or `{"type": "unrestricted"}` if you can't enumerate the domains in advance. Limiting is strongly recommended: it prevents the key from ever being sent to unauthorized hosts.

**`injection_location`** (optional, sibling of `networking`) controls **where** in the outbound request the secret is substituted - `{header: bool, body: bool}`. The two are independent: `allowed_hosts` scopes *which hosts* a substituted request can target; `injection_location` scopes *which parts of the request* the secret is substituted into across all of those hosts. Most services read an API key from a request header, so `{"header": true}` is the narrower configuration - request bodies are often assembled from content the agent is working with, making the body the broader exposure surface. A placeholder in a disabled location is **neither substituted nor stripped** - the literal opaque placeholder string is sent to the third party in that location.

| Operation | `injection_location` semantics |
|---|---|
| Create credential | Omit the field entirely -> both locations enabled. Provide the object -> any field you omit defaults to `false` (`{"header": true}` creates a header-only credential). |
| Update credential | Fields **merge individually** - `{"body": false}` disables body substitution and leaves `header` unchanged. For a running session, the update takes effect on the session's next operation. |

A credential must have at least one location enabled; a create or update that would disable both returns 400, as does explicit `null` for the object or either field (omit instead). The response always returns both fields with their resolved values.

> Warning: **Credentials created in the Console are header-only by default** - unlike the API, where omitting the field enables both. If your client sends the secret in the request body (an API that reads the key from a form or JSON field, say), the placeholder passes through literally and the service rejects it with its own authentication error. Tick body injection in the Console form, or `POST` the credential with `{"injection_location": {"body": true}}`.

> Warning: **Two networking layers, both required.** `networking.allowed_hosts` on the credential controls which requests *use the secret*, not which requests are *allowed*. The agent must also be able to reach the domain at the **environment level** (`unrestricted`, or the host listed in the environment's `allowed_hosts` - see `shared/managed-agents-environments.md`). A domain missing from either layer means the secret-substituted request fails.

> Warning: **Client-side caveats.** Substitution happens at egress, not inside the sandbox - clients that validate the credential *format* locally before making a network request (e.g. a CLI that checks the key starts with `sk-`) will see the opaque placeholder and may fail at startup. If a client rejects the credential before any network call, that's why. For the same reason a client that computes a request signature from the secret (AWS SigV4, for example) signs with the placeholder and the service rejects the request. Substitution is also outbound only, so a client that exchanges the secret for a session token (an OAuth client-credentials grant) receives that token in the sandbox unredacted: do such exchanges yourself and store the resulting token in the vault instead.

> Tip: **Scope the key minimally.** The agent can do anything the key allows; a key with broader permissions than the task needs increases the blast radius if the agent behaves unexpectedly.

**Not supported with self-hosted sandboxes** - `environment_variable` credentials require Anthropic-managed egress. See `shared/managed-agents-self-hosted-sandboxes.md`.

**Constraints (all credential types):**

- **Unique key per vault.** `mcp_server_url` (MCP credentials) and `secret_name` (environment-variable credentials) must be unique among active credentials in a vault; duplicates return a 409.
- **Keys are immutable.** Secret values, `display_name`, and (on environment-variable credentials) `injection_location` can be updated; to change `mcp_server_url`, `secret_name`, `token_endpoint`, or `client_id`, archive the credential and create a new one. Archiving purges the secret and frees the key for a replacement.
- **Maximum 20 credentials per vault.**
- Credentials are stored as provided and **not validated until session runtime** - an invalid credential surfaces as an authentication or downstream error during the session, which is emitted but does not block the session from continuing.

**Scoping:** Vaults are workspace-scoped. Anyone with developer+ role in the API workspace can create, read (metadata only - secrets are write-only), and attach vaults. `vault_ids` can be set at session **create** time but not via session update (the SDK docstring says "Not yet supported; requests setting this field are rejected").

---

## Skills

Skills are reusable, filesystem-based resources that provide your agent with domain-specific expertise: workflows, context, and best practices that transform general-purpose agents into specialists. Unlike prompts (conversation-level instructions for one-off tasks), skills load on-demand and eliminate the need to repeatedly provide the same guidance across multiple conversations.

Skills reach the agent two ways: **attached** through the agent's `skills` array, or **loaded from a GitHub repository** mounted on the session (see § Skills from a GitHub repository below). The agent automatically uses them when relevant to the task at hand:

| Type | What it is |
|---|---|
| **Pre-built Anthropic skills** | Common document tasks (PowerPoint, Excel, Word, PDF). Reference by name (e.g. `xlsx`). |
| **Custom skills** | Skills you've created in your organization via the Skills API. Reference by `skill_id` + optional `version`. |

**Max 500 skills per session, counted once across all its agents.** Agent creation uses `managed-agents-2026-04-01`; the separate Skills API (for managing custom skill definitions) is out of beta and needs no beta header.

### Enabling skills on a session

Skills are attached to the **agent** definition via `agents.create()`:

```ts
const agent = await client.beta.agents.create(
  {
    name: "Financial Agent",
    model: "claude-opus-5-6",
    system: "You are a financial analysis agent.",
    skills: [
      { type: "anthropic", skill_id: "xlsx" },
      { type: "custom", skill_id: "skill_abc123", version: "latest" },
    ],
  }
);
```

Python:

```python
agent = client.beta.agents.create(
    name="Financial Agent",
    model="claude-opus-5-6",
    system="You are a financial analysis agent.",
    skills=[
        {"type": "anthropic", "skill_id": "xlsx"},
        {"type": "custom", "skill_id": "skill_abc123", "version": "latest"},
    ]
)
```

**Skill reference fields:**

| Field | Anthropic skill | Custom skill |
|---|---|---|
| `type` | `"anthropic"` | `"custom"` |
| `skill_id` | Skill name (e.g. `"xlsx"`, `"docx"`, `"pptx"`, `"pdf"`) | Skill ID from Skills API (e.g. `"skill_abc123"`) |
| `version` | `"latest"` or a specific version number | `"latest"` or a specific version number |

`version` is optional on **both** kinds and defaults to `"latest"` - it is not custom-skill-only.

### Skills from a GitHub repository

Skills can also live in your codebase. When a session mounts a repository via the `github_repository` resource (see `shared/managed-agents-environments.md` -> GitHub Repositories), the repository's root `.claude/skills` directory is scanned at session start, and each skill found becomes available to the agent: it sees each discovered skill's name, description, and sandbox path, and reads the skill's `SKILL.md` (plus any scripts/resources it ships) when a task matches.

**The agent can discover any skill in `.claude/skills/<skill-name>/`** - one directory level deep at the repository root. Skills in the following locations are not discoverable: a bare `.claude/skills/SKILL.md` (no skill directory), anything nested deeper (`.claude/skills/tools/code-review/SKILL.md`), a `skills/` directory outside `.claude`, or a `.claude/skills` inside a package subdirectory (though those can still surface when the agent reads files under that subtree). The `SKILL.md` format is the same as uploaded custom skills.

> Warning: **Repository skills are agent instructions - treat them as part of your trust boundary.** Anyone who can commit to a mounted repository (a merged external PR, a compromised dependency, a contributor) can add or edit `.claude/skills/` content, and the platform loads it at session start with no review step - where session tools like `bash` and `web_fetch` give injected instructions real capability. Only mount repositories you trust, and audit `.claude/skills/` before mounting one with external contributors.

Rules:
- **Cloud sandboxes only** - self-hosted sandboxes don't support `github_repository` resources, so they can't load repository skills.
- **Scanned once, at session start**, from the repository state checked out then (the resource's `checkout` branch/commit, else the default branch). Commits pushed mid-session are not picked up - start a new session for updated skills. Repositories added to a *running* session are not scanned either.
- **Coexists with attached skills.** If a repository skill shares a name with an attached skill (or a skill from another mounted repo), both are available, each announced with its own path.

### Skills API

| Operation             | Method   | Path                                            |
| --------------------- | -------- | ----------------------------------------------- |
| Create Skill          | `POST`   | `/v1/skills`                                    |
| List Skills           | `GET`    | `/v1/skills`                                    |
| Get Skill             | `GET`    | `/v1/skills/{id}`                               |
| Delete Skill          | `DELETE` | `/v1/skills/{id}`                               |
| Create Version        | `POST`   | `/v1/skills/{id}/versions`                      |
| List Versions         | `GET`    | `/v1/skills/{id}/versions`                      |
| Get Version           | `GET`    | `/v1/skills/{id}/versions/{version}`            |
| Delete Version        | `DELETE` | `/v1/skills/{id}/versions/{version}`            |

