# Managed Agents - Webhooks

Anthropic can POST to your HTTPS endpoint when a Managed Agents resource changes state - an alternative to holding an SSE stream or polling. Payloads are **thin** (event type + resource IDs only); on receipt, fetch the resource for current state. Every delivery is HMAC-signed.

> **Direction matters.** This page covers *Anthropic -> you* notifications about session/vault state. It does **not** cover *third-party -> you* webhooks that *trigger* a session (e.g. a GitHub push handler that calls `sessions.create()`) - that's ordinary application code on your side with no Anthropic-specific wire format.

---

## Register an endpoint (Console only)

Console -> **Manage -> Webhooks**. There is no programmatic endpoint-management API yet. Secret rotation is supported from the same page.

| Field | Constraint |
|---|---|
| URL | HTTPS on port 443, publicly resolvable hostname |
| Event types | Subscribe per `data.type` - an endpoint receives only the types it is subscribed to |
| Signing secret | `whsec_`-prefixed, 32 bytes, **shown once at creation** - store it |

---

## Verify the signature

Every delivery carries the `webhook-id`, `webhook-timestamp`, and `webhook-signature` headers. **Use the SDK's `client.beta.webhooks.unwrap()`** - it verifies the signature, rejects payloads more than ~5 minutes old, and returns the parsed event. It reads the `whsec_` secret from `ANTHROPIC_WEBHOOK_SIGNING_KEY`. Pass the headers through untouched; don't hand-roll verification against a single `X-Webhook-Signature` header, which is not the wire format.

```python
import anthropic
from flask import Flask, request

client = anthropic.Anthropic()  # reads ANTHROPIC_WEBHOOK_SIGNING_KEY from env
app = Flask(__name__)


@app.route("/webhook", methods=["POST"])
def webhook():
    try:
        event = client.beta.webhooks.unwrap(
            request.get_data(as_text=True),
            headers=dict(request.headers),
        )
    except Exception:
        return "invalid signature", 400

    if event.id in seen_event_ids:  # dedupe retries - id is per-event, not per-delivery
        return "", 204
    seen_event_ids.add(event.id)

    data = event.data
    match data.type:
        case "session.status_idled":
            session = client.beta.sessions.retrieve(data.session_id)
            notify_user(session)
        case "vault_credential.refresh_failed":
            alert_oncall(data.vault_credential_id)

    return "", 204
```

Pass the **raw request body** to `unwrap()` - frameworks that re-serialize JSON (Express `.json()`, Flask `.get_json()`) change the bytes and break the MAC. For other languages, look up the `beta.webhooks.unwrap` binding in `{lang}/managed-agents/README.md` or the SDK repo (`shared/live-sources.md`); don't hand-roll verification.

---

## Payload envelope

```json
{
  "type": "event",
  "id": "whe_9d5c1f7e...",
  "created_at": "2026-03-18T14:05:22Z",
  "data": {
    "type": "session.status_idled",
    "id": "session_01XYZ...",
    "session_id": "session_01XYZ...",
    "organization_id": "8a3d2f1e-...",
    "workspace_id": "c7b0e4d9-..."
  }
}
```

Switch on `data.type`, fetch the resource by the ID named for it, such as `data.session_id` (`data.id` is deprecated), return any **2xx** to acknowledge. `created_at` is when the *event occurred*, not when the delivery was attempted - the `webhook-timestamp` header is the clock for the attempt (see Delivery behavior).

The top-level `id` is the same value as the `webhook-id` header, and it is per *event*, not per delivery - every retry carries it unchanged. Dedupe on it.

---

## Supported `data.type` values

| `data.type` | Fires when |
|---|---|
| `session.status_run_started` | Agent execution kicked off (every transition to `running`) |
| `session.status_idled` | Agent awaiting input (tool approval, custom tool result, or next message) - or paused at its session budget. The webhook payload is thin - list the session's events and check the latest `session.status_idle` event's `stop_reason` (the session object itself has no `stop_reason` field): if it is `budget_reached`, further `user.message` events return a 400 and only a budget change/removal resumes the session (`shared/managed-agents-core.md` § Session budgets). With async tools, this might not fire for a call that waits on you (`shared/managed-agents-async-tools.md`) |
| `session.budget_reached` | The session reached its budget and paused. Fires at most once for each budget value |
| `session.status_rescheduled` | A transient error occurred; the session is retrying automatically |
| `session.status_terminated` | Session ended - **on completion or on error**, not error-only |
| `session.thread_created` | Multiagent: coordinator opened a new subagent thread, or the session's advisor is being consulted (`shared/managed-agents-multiagent.md` -> Advisor) |
| `session.thread_idled` | Child threads only: a subagent thread is waiting for input - or paused because the session reached its budget cap. When the whole session pauses at the cap, a `session.status_idled` webhook also fires and the stream's `session.status_idle` event carries `stop_reason: budget_reached` - unless another thread is waiting on a tool ask, which outranks the cap at the session level (`shared/managed-agents-core.md` § Session budgets). |
| `session.thread_terminated` | A thread ended - child completed its work, or the thread was archived. **Child threads only**; the primary thread's end surfaces as `session.status_terminated` |
| `session.outcome_evaluation_ended` | Outcome grader finished one iteration |
| `session.updated` | Session properties changed (name, configuration) |
| `session.deleted` | Session permanently deleted - no object left to fetch; treat the event itself as final |
| `vault.archived` | Vault was archived |
| `vault.created` | Vault was created |
| `vault.deleted` | Vault was deleted - a `vault_credential.deleted` also fires per underlying credential. No object left to fetch; treat the event itself as final |
| `vault_credential.archived` | Credential archived, directly or via vault archival |
| `vault_credential.created` | Vault credential was created |
| `vault_credential.deleted` | Credential deleted, directly or via vault deletion. No object left to fetch; treat the event itself as final |
| `vault_credential.refresh_failed` | MCP OAuth vault credential failed to refresh |
| `agent.created` | Agent created |
| `agent.updated` | A new agent version was published. Updates that do not create a new version do **not** fire this. |
| `agent.archived` | Agent archived |
| `agent.deleted` | Agent permanently deleted - no object left to fetch; treat the event itself as final |
| `deployment.created` | Scheduled deployment created |
| `deployment.updated` | Deployment properties changed (e.g. schedule edited) |
| `deployment.paused` | Deployment paused - by request, or automatically when a scheduled run fails with a **non-recoverable** error (archived subagent, archived or missing environment). Recoverable failures, including rate limits, do **not** auto-pause. |
| `deployment.unpaused` | Deployment unpaused; schedule resumes |
| `deployment.archived` | Deployment archived - directly, or as a result of agent archival/deletion |
| `deployment.deleted` | Deployment permanently deleted - no object left to fetch; treat the event itself as final |
| `deployment_run.started` | A **scheduled** run started. Manual runs do **not** emit `deployment_run.*` events. |
| `deployment_run.succeeded` | Scheduled run created its session. Same `data.deployment_run_id` as the run's `.started` event - fetch the deployment run for its `session_id`, then subscribe to the session events to follow the work. |
| `deployment_run.failed` | Scheduled run did not create a session. Same `data.deployment_run_id` as the run's `.started` event - fetch the deployment run for `error.type` / `error.message`. |
| `environment.created` | Environment created |
| `environment.updated` | Environment updated with at least one changed field. A no-op update emits nothing. |
| `environment.archived` | Environment archived. Re-archiving an already-archived environment emits nothing. |
| `environment.deleted` | Environment deleted, including delete of an already-archived one. No object left to fetch; treat the event itself as final |
| `memory_store.created` | Memory store created - by you, or by an Anthropic-operated process that clones one of your stores |
| `memory_store.archived` | Memory store archived. Re-archiving an already-archived store emits nothing. |
| `memory_store.deleted` | Memory store deleted, including delete of an already-archived one. Cascades to its memories and versions **without** per-memory events - this single event is the signal. No object left to fetch; treat it as final |

> **There is deliberately no `memory_store.updated`.** Individual memories and memory versions emit no webhook events at all, and neither do an environment's self-hosted work items. If you need per-memory change tracking, poll the memory-versions endpoints (`shared/managed-agents-memory.md`).

> These are **webhook** `data.type` values - a separate namespace from SSE event types (`session.status_idle`, `span.outcome_evaluation_end`, etc. in `shared/managed-agents-events.md`). Don't reuse SSE constants in webhook handlers.

---

## Delivery behavior & pitfalls

- **Duplicates.** An endpoint can receive the same event more than once; every attempt carries the same top-level `event.id` (= the `webhook-id` header). Dedupe on it.
- **Subscription scope.** An event reaches only endpoints subscribed to its type **at the moment it is emitted**. An event emitted while nothing was subscribed is never delivered, and subscribing later does not backfill - subscribe before you need the type.
- **No ordering guarantee.** Events are not delivered in occurrence order: `session.status_idled` may arrive before `session.outcome_evaluation_ended`, and a `.deleted` can arrive before the `.archived` for the same resource. **Drive state from the resource you fetch, not from arrival order.**
- **Retries: up to three attempts** per endpoint per event, with jittered exponential backoff between 5 and 120 seconds. A response that triggers auto-disable is never retried. **After the last attempt fails the event is dropped** - not queued, and with no signal that it was lost. Webhooks are not a durable log: if you must observe every transition, reconcile by listing or fetching the resource.
- **`webhook-timestamp` is re-stamped on every attempt**, so retries don't fail the SDK's five-minute freshness check. It times the *delivery attempt*; use the payload's `created_at` for when the event occurred.
- **Auto-disable - three triggers**, each setting `disabled_reason`, all reversible from Console (events emitted while disabled are **not** replayed):
  - A `3xx` response. Redirects are never followed; disables immediately, on the first attempt. Reason: `auto-disabled: endpoint URL returned a redirect (3xx)`.
  - The URL resolves to a non-public IP at connect time. Disables immediately. Reason: `auto-disabled: endpoint URL resolved to an invalid address`.
  - Continuous failure for a sustained period. Reason: `auto-disabled after sustained delivery failures`. **The trigger is duration, not a delivery count** - a single `2xx` resets the window, so one flaky event can't disable the endpoint.
- **Thin payload is intentional.** Don't expect `stop_reason` (list the session's events for that - the session object has no `stop_reason` field), `outcome_evaluations`, credential secrets, etc. on the webhook body - fetch the resource.
