# Message Threads (beta)

A message thread lets the Messages API keep a conversation on the server for a short time, so that each later request sends only the new messages instead of the whole conversation. It is one new request field, `thread`, on the ordinary `POST /v1/messages`; the response is the usual message. Beta header: `message-threads-2026-08-12`, on **every** request of a thread. Availability: `shared/platform-availability.md`. Full docs: the Message Threads row in `shared/live-sources.md`.

**Not Managed Agents session threads.** "Thread" in `shared/managed-agents-*.md` means a session thread inside a Managed Agents session - a different feature with its own endpoints. Message threads exist only on the Messages API, and there is no API to list, read, or delete one.

## When to use it

Use a thread in long multi-turn loops - an agent's tool loop, a long chat - where every turn would otherwise upload, validate and tokenize the whole conversation again. With a thread, requests stay small and time to first token stays lower and steadier as the conversation grows (for when a thread does and doesn't shorten the wait, see the Message threads entry in `shared/latency-optimization/levers.md`). Threads do not change pricing or rate limits, and they do **not** cache anything for you: you choose the cache breakpoints as without a thread (see Prompt caching below for the limits that differ).

## The request shapes

- **Create** - the first request, as you would send it without a thread (full `messages`, `system`, `tools`), plus `"thread": {"type": "create"}`. The API stores the conversation, including Claude's reply, under the response `id`.
- **Continue** - only the messages since the previous response, plus `"thread": {"type": "continue", "previous_message_id": "<previous response id>"}`. Leave `system` and `tools` out: sending either, even as `null`, is a 400. Continue from the **latest** response `id`; each `id` can be continued once, and a thread is append-only.
- **Replay** - a thread is best-effort. It expires 5 minutes after its last request, and the API deletes it no more than 1 hour after its last use. Each response that the API stores restarts the 5 minutes. When the API can't continue it, the continue request returns a 404 with `error.details.error_code: "thread_not_found"` and doesn't say why. Causes include:
  - the thread expired;
  - the API didn't store the previous turn (for example, a fallback model wrote it, or it ended in a tool call cut off by `max_tokens`);
  - the new messages add something the stored conversation can't take (for example, the first image in a conversation that had none);
  - the request comes from a different organization, workspace, user or service account than the one that created the thread. Use the same API key and workspace throughout, and on Claude Platform on AWS the same IAM role or user.

  To recover, send the full conversation from **your own copy** in a new create request, with `system` and `tools`, and continue from that response's `id`. Check `error_code` first: a 404 for an unknown model is not a thread error. If a continue request returns `thread_not_found` again right after a replay, the API may be unable to store that conversation (a very large one, for example): send it without `thread`.

Your application stays the source of truth: keep every message yourself and build the replay path from the start, because no response says whether the API stored that turn. The new messages on a continue request usually start with a `user` message - your next turn, or the `tool_result` blocks answering the previous response's `tool_use`. Keep Claude's replies in your own copy, but never send a message the thread already has: a continue request that starts with the previous response (as stateless code would send it) returns an error.

| Fields | Rule |
| --- | --- |
| `system`, `tools` | Create request only (with any `cache_control` on them). |
| `model`, `tool_choice`, `thinking`, `mcp_servers` (except each server's authorization token), `context_management`, `output_config`, the `skills` in `container`, top-level `cache_control`, the set of `anthropic-beta` values | Fixed fields: same value on every request; a change is a 400 `thread_fingerprint_mismatch` naming the fields. To change one, start a new thread (create request with the full conversation). |
| `max_tokens`, `stop_sequences`, `stream`, `metadata`, `service_tier`, and other fields not listed here (but see `fallbacks` under Edge cases) | Can change each turn. |

The API does not store MCP server URLs or tokens, or the container `id`: send `mcp_servers` and `container` on every request that uses them.

To change `system` or `tools`, start a new thread: send the full conversation in a create request with the new values. On Claude Fable 5.2, Claude Mythos 5.2, Claude Fable 5.1, Claude Mythos 5.1, Claude Opus 5.6, Claude Opus 5.5, Claude Sonnet 5.6, Claude Sonnet 5.5, and Claude Haiku 5.5, that change makes the `thinking` and `redacted_thinking` blocks already in the conversation invalid, and the create request can return a 400. To avoid it, leave every `thinking` and `redacted_thinking` block out of the conversation you send. The model then answers without that earlier reasoning. See the Preserved thinking page: `https://platform.claude.com/docs/en/build-with-claude/preserved-thinking.md`.

## Use the SDK thread helper

Prefer the SDK helper over sending `thread` yourself. It adds the beta header, creates the thread on the first turn, leaves `system` and `tools` out of continue requests, keeps the full conversation in memory, and replays it once on `thread_not_found`, `thread_already_continued` or `thread_continue_in_flight`. It keeps the conversation only in memory; if the conversation must outlive the process, keep your own copy. Only these SDK releases or later have the helper, the `thread` request parameter and the tool runner's `thread` option: Python `anthropic` 2.2.0, TypeScript `@anthropic-ai/sdk` 1.2.0, Go `github.com/anthropics/anthropic-sdk-go/v2` v2.2.0, Java 3.2.0, C# `Anthropic` 13.2.0, PHP 1.2.0, Ruby 2.2.0. If the installed SDK has no thread helper, ask the user before upgrading it (an upgrade across a major version or to a new API version goes through this skill's `upgrade` or `api-version` subcommand). The Rust SDK has the `thread` parameter but no helper.

```python
import anthropic

client = anthropic.Anthropic()

# Creating the helper sends no request.
thread = client.beta.messages.thread(
    model="claude-opus-5-6",
    max_tokens=16000,
    cache_control={"type": "ephemeral"},  # optional: cache each turn
    system="You are a support agent for Acme. Keep replies short.",
    unsupported_request_behavior="continue_unthreaded",  # if the API refuses threads (for example, for an organization with HIPAA readiness enabled), send without thread
)

thread.send({"role": "user", "content": "Hi! I have a question about an order."})  # creates the thread
reply = thread.send({"role": "user", "content": "How long does standard shipping take?"})  # continues it

for block in reply.content:
    if block.type == "text":
        print(block.text)
```

```typescript
import Anthropic from "@anthropic-ai/sdk";

const client = new Anthropic();

const thread = client.beta.messages.thread({
  model: "claude-opus-5-6",
  max_tokens: 16000,
  cache_control: { type: "ephemeral" },
  system: "You are a support agent for Acme. Keep replies short.",
  unsupportedRequestBehavior: "continue_unthreaded",
});

await thread.send({ role: "user", content: "Hi! I have a question about an order." });
const reply = await thread.send({ role: "user", content: "How long does standard shipping take?" });
```

Other SDKs (same behavior): C# `client.Beta.Messages.Thread(new ThreadCreateParams { ..., Messages = [] })` (an extension method in `Anthropic.Helpers.Beta`; `Messages` is required) then `await thread.Send(...)`; Go `client.Beta.Messages.NewThread(anthropic.BetaMessageThreadCreateParams{...})` then `thread.Send(ctx, anthropic.BetaMessageThreadSendParams{...})`; Java `client.beta().messages().thread(ThreadCreateParams.builder()...build())` then `thread.send("...")`; PHP `$client->beta->messages->thread(...)` then `$thread->send([...])`; Ruby `client.beta.messages.thread(...)` then `thread.send_message({...})`. More helper methods (streaming a turn, `append`, `update`, `fork`, `params`, a tool runner on the thread, structured output) are in the docs page's "How the SDK helper behaves" section.

What the helper leaves to you: it does not retry a dropped stream (call its send method with no messages to re-send the interrupted turn). When you stream a turn, read the stream to its end or close it, so the thread is free for the next turn. By default, `thread_fingerprint_mismatch` and `thread_unsupported_request` errors reach your code. Created with `continue_unthreaded`, as in the samples above (spelling per language on the docs page), the helper answers a `thread_unsupported_request` by sending that turn and every later one without `thread`. It does the same when a continue request right after a replay returns `thread_not_found` again (a conversation the API can't store); without the setting, such a conversation is replayed in full on every turn. Once a thread has a response, the helper refuses a turn that changes `system` or `tools`: start a new thread from its params, or fork it and update the fork before its first turn. Both send the whole conversation in a new create request, so the note on thinking blocks above applies: to leave those blocks out, start from the params with them removed from `messages`, because a fork keeps them.

**Tool runner.** In SDK releases that ship the thread helper, the beta tool runner uses a thread by default on platforms that support threads. Its thread uses `continue_unthreaded`: after a `thread_unsupported_request` error it re-sends that turn, and every later turn, without `thread`. On a thread, `system` and `tools` can't change between turns; if your code changes them mid-run, create a new runner (a new thread) for the change, or turn the thread off when you create the runner (Python `tool_runner(..., thread=False)`, TypeScript `toolRunner({ ..., thread: false })`; other languages on the docs page). If the conversation carries over, the note on thinking blocks above applies.

## Sending `thread` yourself

With an SDK's ordinary `create`, put the beta in `betas` (with cURL, send the `anthropic-beta` header) and send `thread` on each request. Your code keeps the history and replays it:

```python
import anthropic
from anthropic.types.beta import BetaMessage, BetaMessageParam

client = anthropic.Anthropic()
SYSTEM = "You are a support agent for Acme. Keep replies short."
history: list[BetaMessageParam] = []  # your own copy of the whole conversation
previous_id: str | None = None
replayed = False  # the last reply came from a replay
threaded = True  # False once this conversation can't use a thread


def error_code(e: anthropic.APIStatusError) -> object:
    body = e.body if isinstance(e.body, dict) else {}
    return ((body.get("error") or {}).get("details") or {}).get("error_code")


def send(new_messages: list[BetaMessageParam]) -> BetaMessage:
    global previous_id, replayed, threaded
    reply = None
    if threaded and previous_id is not None:
        try:
            reply = client.beta.messages.create(
                model="claude-opus-5-6", max_tokens=16000, cache_control={"type": "ephemeral"},  # same fixed fields as the create request
                messages=new_messages,  # only the new messages; no system or tools
                thread={"type": "continue", "previous_message_id": previous_id},
                betas=["message-threads-2026-08-12"],
            )
            replayed = False
        except anthropic.APIStatusError as e:  # the thread can't be continued: replay, or go without one, below
            code = error_code(e)
            if code == "thread_unsupported_request" or (code == "thread_not_found" and replayed):
                threaded = False
            elif code not in ("thread_not_found", "thread_already_continued", "thread_continue_in_flight"):
                raise
    if reply is None and threaded:  # first turn, or replay: the full conversation in a new thread
        try:
            reply = client.beta.messages.create(
                model="claude-opus-5-6", max_tokens=16000, cache_control={"type": "ephemeral"},
                system=SYSTEM,
                messages=history + new_messages,
                thread={"type": "create"},
                betas=["message-threads-2026-08-12"],
            )
            replayed = previous_id is not None
        except anthropic.APIStatusError as e:
            if error_code(e) != "thread_unsupported_request":
                raise
            threaded = False
    if reply is None:  # no thread for this conversation: send all of it on every turn
        reply = client.beta.messages.create(
            model="claude-opus-5-6", max_tokens=16000, cache_control={"type": "ephemeral"},
            system=SYSTEM,
            messages=history + new_messages,
        )
    if reply.stop_reason == "refusal":  # don't continue this thread. Next turn, leave out or rephrase new_messages
        # (a pending tool_use still needs a tool_result)
        previous_id = None
        return reply
    history.extend(new_messages)  # record the turn only once it succeeded
    history.append({"role": "assistant", "content": reply.content})
    previous_id = reply.id
    return reply


send([{"role": "user", "content": "Hi! I have a question about an order."}])
reply = send([{"role": "user", "content": "How long does standard shipping take?"}])
```

## Async tools on a thread

This section is for conversations that use async tools. `shared/async-tools.md` defines its terms (running result, late result, the wait tool).

A message thread is short-lived, so a call that runs for minutes can outlive the thread. The request that sends the call's late result then returns a 404 error, and you replay the conversation. If that would happen to most of your late results, send the conversation without `thread`.

Follow these rules:

- **Declare the wait tool on the create request.** A continue request can't send `tools`.
- **Put a late result first.** A late result goes in the continue request's first message. In that message, it goes before any text.
- **Plan for a 404 error.** A continue request that sends a result can return a 404 error with the code `thread_not_found`. Plan for it each time you send a late result. It can happen even on a thread that you have just used. Some threads don't accept late results at all, and only this error tells you so.
- **Replay to recover.** Replay the conversation from your own copy in a new create request that includes the result. A create request accepts every result that a request without `thread` accepts. The new thread can expire too, and on some threads each request with a later result returns the error again.
- **Replay to change an earlier message.** "After a response that you leave out" in `shared/async-tools.md` has you change the `user` message that you sent last. On a thread, a later request can't change an earlier message. Edit your own copy and replay the conversation in a new thread.
- **With the SDK's thread helper.** The helper's replay resends a running result or a late result as you sent it. A call to the helper can fail before a response starts. That includes an API error. The helper then drops the messages you gave to that call, so send them again.

This paragraph is for a thread that sends the `compact_20260112` edit, in the one form that the docs page Compaction at a token threshold allows on a thread. If a call is still running at a `compaction` block, send the full conversation without `thread` but still with the `compact_20260112` edit: keep the messages before the block and pass the block back after them. Go on without `thread` until a later `compaction` block has a summary and no call is running at it. Then, start the next thread from that block alone. "When an async tool call is still running" on that page has the steps: `https://platform.claude.com/docs/en/build-with-claude/compaction-threshold.md`.

The docs page Async tools with other features lists the results to expect the 404 error for: `https://platform.claude.com/docs/en/agents-and-tools/tool-use/async-tools-with-other-features.md`.

## Edge cases

- **Streaming** - the response `id` arrives in `message_start`, but continue from it only after `message_stop` (a continue request sent earlier can return a 404). If a continue stream drops before `message_stop`, send the same continue request again; on `thread_already_continued` or `thread_continue_in_flight`, replay.
- **`pause_turn`** - resume with a continue request from that response's `id` and `"messages": []`; on a 404, replay including the paused response. Don't send a new `user` message while paused.
- **Refusal** (`stop_reason: "refusal"`) - don't continue the thread; start a new one that leaves out or rephrases the turn that led to it. The helper does this, and so does the loop above.
- **Output that never matches its schema** (`stop_reason: "schema_enforcement_failed"`, or an `error` event on a stream) - the API might not store the response, but the SDK helper can keep it. If you add a schema or strict tools to the loop above, leave that response out of `history` and start a new thread without it, rather than waiting for a 404 (`shared/tool-use-concepts.md` -> When output doesn't match the schema).
- **Server-side `fallbacks`** - on the Claude API, send `fallbacks` on every request of a thread or on none (its value may change; adding or dropping it is a 400 `thread_fingerprint_mismatch`). A thread keeps one model, so a response with a `fallback_message` entry in `usage.iterations` is not stored: send the full conversation (that response and your next message) in a new create request, keeping the server-side fallback beta header. The helper does this. To stay on the fallback model instead, start a new thread with `model` set to the model in that `fallback_message` entry and without `fallbacks`. On a Claude Opus 5.6 or Claude Sonnet 5.6 thread, the API might skip fallback models with no error and return the refusal; to have them tried, send the full conversation without a thread. With a tool runner that uses a thread, turn it off (Tool runner, above).
- **Prompt caching** - to cache each turn, send a top-level `cache_control` on every request; it is a fixed field. The API applies it to the last cacheable block of each request's `messages`, and nothing is cached until the full conversation, together with `system` and `tools`, reaches the minimum cacheable length. A request with `thread` can carry at most 4 `cache_control` breakpoints: the top-level one counts, and the create request's `system` and `tools` breakpoints count again on every continue request (a fifth returns a 400 `thread_unsupported_request`). You can't move or remove a breakpoint once sent. If you put breakpoints on message blocks yourself, strip them from earlier messages when you replay and keep one on the last block.
- **Compacting a conversation** - a thread is append-only, so you can't replace its earlier turns with a summary. To compact a conversation, start a new thread from the summary: write the summary in your code, and send it as an ordinary message in a new create request, with `system` and `tools`.

## Errors and unsupported features

| Status | `error_code` | What to do |
| --- | --- | --- |
| 404 | `thread_not_found` | Replay the full conversation in a new create request. |
| 400 | `thread_fingerprint_mismatch` | Keep fixed fields the same, or start a new thread. |
| 400 | `thread_already_continued` | Continue from the latest response `id`; replay if you never received it. |
| 400 | `thread_continue_in_flight` | Wait for the other request and continue from its `id`, or replay. |
| 400 | `thread_unsupported_request` | `error.details.unsupported` names the feature when present; remove it or send without `thread`. |

These errors come before the model runs: no tokens are used and the thread is unchanged. Some thread 400s carry no `error_code`, such as a continue request without `previous_message_id` or with `system` or `tools`. Threads don't support Message Batches, token counting (count the full conversation with `system` and `tools` instead), compaction, context editing (except `clear_thinking_20251015` with `keep: "all"`), or organizations with HIPAA readiness or Inference hooks enabled. Compaction on demand is not available with threads: a request with `thread` returns a 400 if it sets the `compaction` parameter, or if it sends a `compaction` block with the `compact-2026-09-04` beta header. To compact, see "Compacting a conversation" under Edge cases. Treat an `unsupported` value you don't recognize as "send without `thread`".

Message threads are not ZDR eligible. Using this feature does not affect your use of other ZDR eligible features. The API holds a thread in memory, encrypted under a server-managed key, never writes it to durable storage, and deletes it no more than 1 hour after its last use. A thread holds files by reference, so keep every file the conversation uses available.
