# Claude Model Catalog

**Only use exact model IDs listed in this file.** Never guess or construct model IDs - incorrect IDs will cause API errors. Use aliases wherever available. For the latest information, fetch the Models Overview URL in `shared/live-sources.md`, or query the Models API directly (see Programmatic Model Discovery below).

## Programmatic Model Discovery

For **live** capability data - context window, max output tokens, feature support (thinking, vision, effort, structured outputs, etc.) - query the Models API instead of relying on the cached tables below. Use this when the user asks "what's the context window for X", "does model X support vision/thinking/effort", "which models support feature Y", or wants to select a model by capability at runtime.

```python
m = client.models.retrieve("claude-opus-4-8")
m.id                 # "claude-opus-4-8"
m.display_name       # "Claude Opus 4.8"
m.max_input_tokens   # context window (int)
m.max_tokens         # max output tokens (int)

# capabilities is a typed object, or None - check .supported at the leaf
if caps := m.capabilities:
    caps.image_input.supported                 # vision
    caps.thinking.types.adaptive.supported     # adaptive thinking
    caps.effort.max.supported                  # effort: max (also low/medium/high)
    caps.structured_outputs.supported
    caps.context_management.supported

# filter across all models - iterate the page object directly (auto-paginates); do NOT use .data
[m for m in client.models.list()
 if m.capabilities and m.capabilities.thinking.types.adaptive.supported
 and (m.max_input_tokens or 0) >= 200_000]
```

Every field is a typed attribute, `capabilities` included: bracket access raises `TypeError`. Some entries, such as `context_management.compact_20260112`, can be `None`. TypeScript SDK: same method names, also auto-paginates on iteration.

### Raw HTTP

```bash
curl https://api.anthropic.com/v1/models/claude-opus-4-8 \
  -H "x-api-key: $ANTHROPIC_API_KEY" \
  -H "anthropic-version: 2026-10-21"
```

```json
{
  "id": "claude-opus-4-8",
  "display_name": "Claude Opus 4.8",
  "max_input_tokens": 1000000,
  "max_tokens": 128000,
  "capabilities": {
    "image_input": {"supported": true},
    "structured_outputs": {"supported": true},
    "thinking": {"supported": true, "types": {"enabled": {"supported": false}, "adaptive": {"supported": true}}},
    "effort": {"supported": true, "low": {"supported": true}, ..., "max": {"supported": true}},
    ...
  }
}
```

## Current Models (recommended)

| Friendly Name     | Alias (use this)    | Full ID                       | Context        | Max Output | Status |
|-------------------|---------------------|-------------------------------|----------------|------------|--------|
| Claude Fable 5.2    | `claude-fable-5-2`      | -                             | 1M             | 128K       | Active |
| Claude Mythos 5.2   | `claude-mythos-5-2`     | -                             | 1M             | 128K       | Active (verified organizations only) |
| Claude Fable 5.1    | `claude-fable-5-1`      | -                             | 1M             | 128K       | Active |
| Claude Mythos 5.1   | `claude-mythos-5-1`     | -                             | 1M             | 128K       | Active (verified organizations only) |
| Claude Fable 5 | `claude-fable-5` | -                             | 1M             | 128K       | Active |
| Claude Mythos 5 | `claude-mythos-5` | -                          | 1M             | 128K       | Active (verified organizations only) |
| Claude Opus 5.6 | `claude-opus-5-6` | - | 1M | 128K | Active |
| Claude Opus 5.5 | `claude-opus-5-5` | -                             | 1M             | 128K       | Active |
| Claude Opus 5     | `claude-opus-5`       | -                             | 1M             | 128K       | Active |
| Claude Opus 4.8   | `claude-opus-4-8`   | -                             | 1M             | 128K       | Active |
| Claude Opus 4.7   | `claude-opus-4-7`   | -                             | 1M             | 128K       | Active |
| Claude Opus 4.6   | `claude-opus-4-6`   | -                             | 1M             | 128K       | Active |
| Claude Sonnet 5.6 | `claude-sonnet-5-6` | - | 1M | 128K | Active |
| Claude Sonnet 5.5 | `claude-sonnet-5-5` | -                     | 1M             | 128K       | Active |
| Claude Sonnet 5 | `claude-sonnet-5` | -                         | 1M             | 128K       | Active |
| Claude Sonnet 4.6 | `claude-sonnet-4-6` | -                             | 1M             | 128K       | Active |
| Claude Haiku 5.5 | `claude-haiku-5-5` | -                             | 1M             | 128K       | Active |
| Claude Haiku 4.5  | `claude-haiku-4-5`  | `claude-haiku-4-5-20251001`   | 200K           | 64K        | Active |

### Model Descriptions
- **Claude Fable 5.2** - Anthropic's most capable model open to all customers, for demanding reasoning and long-horizon agentic work; the current Fable. Successor to Claude Fable 5.1 at a lower price ($8 / $40 per MTok; cache reads $0.20/MTok - 0.025x; 5-minute cache writes $10, 1-hour $16; batch $4 / $20). Same API surface as Claude Fable 5.1 (thinking always on, default effort `high`, no prefill, no sampling params, forced `tool_choice` 400s, `refusal` stop reason, 512-token cache minimum, same tokenizer, 1M context, 128K max output) with four breaking changes: the history-editing check is enforced for **every** account; no model released earlier reads its thinking blocks, Claude Fable 5.1 included (Claude Fable 5.2 reads theirs on the Claude API and, where offered, Google Cloud Vertex AI); the earlier `computer_20251124` computer use tool returns a 400 on every platform except Amazon Bedrock (use `computer_toolset_20260801`); and with the advisor tool a Claude Fable 5.2 executor accepts only `claude-fable-5-2` or `claude-mythos-5-2` as its advisor. Thinking blocks work only in the account that produced them or one linked to it. Structured outputs are not available in a CMEK organization. Covered Model: 30-day retention required - ZDR orgs get `400 invalid_request_error`. No Priority Tier; fast mode: SKILL.md -> Fast Mode; its own rate limit, separate from the one Claude Fable 5.1 and Claude Fable 5 share. For most workloads start with Claude Opus 5.6 and move here when evals at higher effort still fall short. See `shared/model-migration.md` -> Migrating to Claude Fable 5.2.
- **Claude Mythos 5.2** - The same model as Claude Fable 5.2 (same capabilities, limits, per-token pricing and API behavior, the every-account history-editing check included), available only to organizations verified through Anthropic's verification programs, such as the Cyber Verification Program. Available on the Claude API and Claude Models on Google Cloud (Anthropic managed); confirm other platforms on its docs page (the docs don't list it for Claude Platform on AWS). Shares one combined rate limit with Claude Mythos 5.1 and Claude Mythos 5. Use it only when the org has that access; otherwise use `claude-fable-5-2`.
- **Claude Fable 5.1** - The previous Fable, still served and selectable by id; prefer `claude-fable-5-2` for new work. Successor to Claude Fable 5 in the same tier at the same per-token price ($10/$50 per MTok; cache reads $0.25/MTok - 0.025x, a quarter of Claude Fable 5's; batch $5/$25); stronger long-running agentic coding, knowledge work with documents/spreadsheets/slides, multistep research, vision, long-context retrieval, and computer use. Same API surface as Claude Fable 5 (thinking always on, no prefill, no sampling params, `refusal` stop reason, 512-token cache minimum) with three breaking changes: forced tool use (`tool_choice` `any` / `tool`) returns a 400; thinking blocks are bound to the producing model (only Claude Mythos 5.1 (and the later Claude Fable 5.2 and Claude Mythos 5.2) can read them - other models drop them); and editing earlier turns invalidates thinking blocks ("preserved thinking"; edited history might or might not get a 400 (on Bedrock and Vertex, the 400 applies to accounts and projects that first used Claude there on or after August 31, 2026; earlier ones might or might not get it), and enforcement scope is decided per model; the opt-in controls beta is on the Claude API, Claude Platform on AWS, Bedrock, and Vertex - Foundry unconfirmed, `shared/platform-availability.md`). Adds per-message `effort`, turn-scoped `clear_at` system messages, `thinking.display: "updates"` progress updates, and content provenance. Same tokenizer as Claude Fable 5; 1M context (default), 128K max output. Covered Model: 30-day retention required (ZDR only if expressly authorized by Anthropic) - ZDR orgs get `400 invalid_request_error`, as on Claude Fable 5. No Priority Tier; shares a rate-limit pool with Claude Fable 5. See `shared/model-migration.md` -> Migrating to Claude Fable 5.1 from Claude Fable 5.
- **Claude Fable 5** / **Claude Mythos 5** (`claude-fable-5` / `claude-mythos-5`) - an earlier Fable / Mythos release: same tier, limits and per-token pricing as Claude Fable 5.1, except cache reads at $1/MTok rather than $0.25; Claude Fable 5.1 adds three breaking API changes over them (see above). Still served and selectable by id. Claude Mythos 5 ran no safety classifiers, so `stop_reason: "refusal"` does not occur on it. Prefer `claude-fable-5-2` for new work.
- **Claude Mythos 5.1** - The previous Mythos: the same model as Claude Fable 5.1 (same capabilities, limits, per-token pricing, API behavior - except that the API enforces its history-editing check by default on the Claude API, Vertex and Foundry), offered only to verified organizations; successor to Claude Mythos 5 (which itself succeeded the invitation-only `claude-mythos-preview`). Unlike Claude Mythos 5 it runs safeguards that depend on the access program, so handle `stop_reason: "refusal"`. Not offered on Claude Platform on AWS. Prefer `claude-mythos-5-2` for new work where the org has access; otherwise use `claude-fable-5-2`.
- **Claude Opus 5.6** - The current Opus and the default model. Successor to Claude Opus 5.5 at the same price ($4 / $20 per MTok; cache reads $0.20), with 1M context, 128K max output, thinking always on and default effort `medium`. What changes: 30-day data retention is required unless Anthropic has authorized the organization to use it with zero data retention, structured outputs and strict tools can stop with `schema_enforcement_failed`, `display: "summarized"` text arrives only when the thinking block ends, the history-editing check is enforced for every account, thinking blocks don't carry to earlier models and work only in the account that produced them or one linked to it, and there is no fast mode (unless the docs list it), 300K batch output or `computer_20251124` (even on Amazon Bedrock). See `shared/model-migration.md` -> Migrating to Claude Opus 5.6.
- **Claude Opus 5.5** - Successor to Claude Opus 5 in the Opus line for long-running agentic coding and knowledge work, at a lower price ($4 / $20 per MTok; cache reads $0.20). Same 1M context, 128K output, tokenizer, and feature set as Claude Opus 5, with four breaking changes: thinking can't be disabled (effort is the only control, default `medium`), forced `tool_choice` 400s, thinking blocks are tied to the model and the conversation, and computer use needs the `computer_toolset_20260801` toolset. Broader safety classifiers (`bio` joins `cyber` and `reasoning_extraction`). The previous Opus, still served; see `shared/model-migration.md` -> Migrating to Claude Opus 5.5.
- **Claude Opus 5** - For complex agentic coding and enterprise work; a step-change over Claude Opus 4.8, strongest on deep reasoning, agentic and long-horizon work, and test-time compute scaling, at half the cost of Claude Fable 5.1 (the Fable models remain the highest-capability tier). Safety classifiers can return `stop_reason: "refusal"` - handle it before reading `content`. A drop-in upgrade at Opus 4.8's pricing ($5/$25 per MTok) with the same feature set. Thinking is on by default (omitting `thinking` runs adaptive; `{type: "adaptive"}` is equivalent), and `thinking: {type: "disabled"}` is available only at effort `high` or lower - pairing it with `xhigh`/`max` returns a 400. Raw thinking tokens are never returned. Full effort ladder through `max`; 512-token prompt-cache minimum (down from 1024 on Opus 4.8); fast mode on the Claude API only. Elevated cybersecurity safeguards. Separate rate-limit bucket from the combined Opus 4.x pool. 1M context window (default and maximum), 128K max output. See `shared/model-migration.md` -> Migrating to Claude Opus 5.
- **Claude Opus 4.8** - The most capable model in the Opus 4 series - highly autonomous, strong on long-horizon agentic work, knowledge work, and memory; clearer, warmer writing. Same API surface as Opus 4.7 (adaptive thinking only; sampling parameters and `budget_tokens` removed). 1M context window at standard API pricing (no long-context premium). See `shared/model-migration.md` -> Migrating to Opus 4.8 - a 4.7 -> 4.8 move is a model-ID swap plus prompt re-tuning, no new breaking changes.
- **Claude Opus 4.7** - Older Opus. Highly autonomous; strong on long-horizon agentic work, knowledge work, vision, and memory. Adaptive thinking only; sampling parameters and `budget_tokens` removed. 1M context window. See `shared/model-migration.md` -> Migrating to Opus 4.7.
- **Claude Opus 4.6** - Older Opus. Supports adaptive thinking (recommended), 128K max output tokens (requires streaming for large outputs). 1M context window.
- **Claude Sonnet 5.6** - The current Sonnet. Successor to Claude Sonnet 5.5 at the same price ($2 / $10 per MTok; cache reads $0.10), with 1M context and 128K max output. Thinking can't be turned off (`between_tools` returns a 400) and default effort is `medium`, down from `high`. The changes listed for Claude Opus 5.6 apply too, except that data retention isn't required. See `shared/model-migration.md` -> Migrating to Claude Sonnet 5.6.
- **Claude Sonnet 5** - An earlier Sonnet; near-Opus quality on coding and agentic work. Adaptive thinking on by default (omitting `thinking` runs adaptive); manual `budget_tokens` removed; non-default sampling parameters rejected (on API version `2026-10-21`, any value is rejected). `effort` supports `low`/`medium`/`high`/`xhigh`/`max`. New tokenizer (~30% more tokens for the same text vs Sonnet 4.6). High-resolution vision (2576px). 1M context window, 128K max output. See `shared/model-migration.md` -> Migrating to Claude Sonnet 5.
- **Claude Sonnet 5.5** - The previous Sonnet, still served. Successor to Claude Sonnet 5 in the Sonnet line, at the same prices ($2 / $10 per MTok), except cache reads at $0.10. Same tokenizer as Claude Sonnet 5; 1M context, 128K max output. Adaptive thinking on by default; effort default `high`, with recalibrated levels. Five breaking changes: `thinking: {type: "disabled"}` returns a 400 (send `{type: "between_tools"}` at effort `high` or below to turn thinking off), forced `tool_choice` 400s, thinking blocks are tied to the model and the conversation, computer use on the Claude API and Google Cloud needs the `computer_toolset_20260801` toolset, and the advisor tool rejects Claude Opus 4.8, Claude Opus 4.7, and Claude Sonnet 5 advisors. See `shared/model-migration.md` -> Migrating to Claude Sonnet 5.5.
- **Claude Sonnet 4.6** - Previous-generation Sonnet. Supports adaptive thinking (recommended). 1M context window. 128K max output tokens.
- **Claude Haiku 5.5** - The current Haiku and the default when the user asks for Haiku: the fast, low-cost model for high-volume, latency-sensitive work such as classification, routing, extraction, and sub-agent tasks. Successor to Claude Haiku 4.5 with a 1M context window and 128K max output, at $0.10 / $0.50 per MTok when the prompt is 100K tokens or fewer and $0.50 / $2.50 above that. Adaptive thinking only, on by default (`{type: "disabled"}` is accepted at effort `high` or below); `effort` from `low` through `max`, default `medium`. Breaking for code written for Claude Haiku 4.5: `budget_tokens`, non-default sampling parameters (on API version `2026-10-21`, any value is rejected), and assistant prefill return a 400, on the Claude API and Google Cloud computer use needs the `computer_toolset_20260801` toolset, and editing earlier turns invalidates replayed thinking blocks (preserved thinking). Thinking text is omitted by default (`display: "summarized"` to see summaries). A newer tokenizer counts the same text as about 30% more tokens. Safety classifiers can return `stop_reason: "refusal"`, and there is no server-side fallback for this model. See `shared/model-migration.md` -> Migrating to Claude Haiku 5.5.
- **Claude Haiku 4.5** - Previous-generation Haiku, still served. 200K context window, 64K max output, manual extended thinking with `budget_tokens`, no `effort` parameter.

## Deprecated Models (retiring soon)

Statuses and dates in this table and the ones below are for the Claude API, Claude Platform on AWS, Claude Models on Google Cloud (Anthropic managed) and Microsoft Foundry; Amazon Bedrock and Claude Models on Google Cloud (Google managed) set their own schedules.

| Friendly Name     | Alias (use this)    | Full ID                       | Status     | Retires      |
|-------------------|---------------------|-------------------------------|------------|--------------|
| Claude Opus 4.5   | `claude-opus-4-5`   | `claude-opus-4-5-20251101`    | Deprecated | Jan 22, 2027 |
| Claude Mythos Preview | -               | `claude-mythos-preview`       | Deprecated | TBA          |

## Retired Models (no longer available)

| Friendly Name     | Full ID                       | Retired     |
|-------------------|-------------------------------|-------------|
| Claude Sonnet 4.5 | `claude-sonnet-4-5-20250929`  | Nov 30, 2026 (Amazon Bedrock's `bedrock-runtime` still serves it) |
| Claude Opus 4.1   | `claude-opus-4-1-20250805`    | Aug 5, 2026 |
| Claude Sonnet 4   | `claude-sonnet-4-20250514`    | Jun 15, 2026 |
| Claude Opus 4     | `claude-opus-4-20250514`      | Jun 15, 2026 |
| Claude Haiku 3    | `claude-3-haiku-20240307`     | Apr 20, 2026 |
| Claude Sonnet 3.7 | `claude-3-7-sonnet-20250219`  | Feb 19, 2026 |
| Claude Haiku 3.5  | `claude-3-5-haiku-20241022`   | Feb 19, 2026 |
| Claude Opus 3     | `claude-3-opus-20240229`      | Jan 5, 2026 |
| Claude Sonnet 3.5 | `claude-3-5-sonnet-20241022`  | Oct 28, 2025 |
| Claude Sonnet 3.5 | `claude-3-5-sonnet-20240620`  | Oct 28, 2025 |
| Claude Sonnet 3   | `claude-3-sonnet-20240229`    | Jul 21, 2025 |
| Claude 2.1        | `claude-2.1`                  | Jul 21, 2025 |
| Claude 2.0        | `claude-2.0`                  | Jul 21, 2025 |

## Resolving User Requests

When a user asks for a model by name, use this table to find the correct model ID:

| User says...                              | Use this model ID              |
|-------------------------------------------|--------------------------------|
| "fable", "fable 5.2", "most capable model" | `claude-fable-5-2`                 |
| "most powerful"                           | `claude-fable-5-2`                 |
| "mythos", "mythos 5.2"                    | `claude-mythos-5-2` (verified organizations only; otherwise use `claude-fable-5-2`) |
| "fable 5.1", "mythos 5.1" (previous version) | `claude-fable-5-1` / `claude-mythos-5-1` (still served; prefer `claude-fable-5-2` / `claude-mythos-5-2` for new work) |
| "fable 5", "mythos 5" (older version) | `claude-fable-5` / `claude-mythos-5` (still served; prefer `claude-fable-5-2` for new work) |
| "mythos preview"                          | `claude-mythos-5-2` (successor to `claude-mythos-preview` - see migration guide) |
| "opus"                                    | `claude-opus-5-6`                   |
| "opus 5"                                  | `claude-opus-5`             |
| "opus 5.5"                                | `claude-opus-5-5` |
| "opus 5.6"                                | `claude-opus-5-6` |
| "opus 4.8"                                | `claude-opus-4-8`              |
| "opus 4.7"                                | `claude-opus-4-7`              |
| "opus 4.6"                                | `claude-opus-4-6`              |
| "opus 4.5"                                | `claude-opus-4-5` (deprecated, retires 2027-01-22 - suggest `claude-opus-5-6`) |
| "opus 4.1"                                | Retired - suggest `claude-opus-5-6` |
| "opus 4", "opus 4.0"                      | Retired - suggest `claude-opus-5-6` |
| "sonnet", "balanced"                      | `claude-sonnet-5-6`           |
| "sonnet 5"                                | `claude-sonnet-5`           |
| "sonnet 5.5"                              | `claude-sonnet-5-5` |
| "sonnet 5.6"                              | `claude-sonnet-5-6` |
| "cheapest sonnet", "newest sonnet", "latest sonnet" (any attribute phrasing) | `claude-sonnet-5-6` |
| "sonnet 4.6"                              | `claude-sonnet-4-6`            |
| "sonnet 4.5"                              | Retired on Anthropic-operated platforms - suggest `claude-sonnet-5-6` |
| "sonnet 4", "sonnet 4.0"                  | Retired - suggest `claude-sonnet-5-6` |
| "sonnet 3.7"                              | Retired - suggest `claude-sonnet-5-6` |
| "sonnet 3.5"                              | Retired - suggest `claude-sonnet-5-6` |
| "haiku", "fast", "cheap"                  | `claude-haiku-5-5`             |
| "haiku 5.5"                               | `claude-haiku-5-5` |
| "newest haiku", "latest haiku" (any attribute phrasing) | `claude-haiku-5-5` |
| "haiku 4.5"                               | `claude-haiku-4-5`             |
| "haiku 3.5"                               | Retired - suggest `claude-haiku-5-5` |
| "haiku 3"                                 | Retired - suggest `claude-haiku-5-5` |
