# Platform Availability

Which features work on which provider platform. **This table is the single source of truth in this skill** - per-feature sections elsewhere point here instead of restating availability. When writing code for a third-party platform (Bedrock, Vertex, Foundry) or Claude Platform on AWS, check this table first; a feature not supported there means use the first-party Claude API surface or a different approach.

Columns: **1P** = first-party Claude API, **P-AWS** = Claude Platform on AWS (Anthropic-operated, same-day parity), **Bedrock** = Amazon Bedrock, **Vertex** = Google Cloud Vertex AI, **Foundry** = Microsoft Foundry. Yes = GA, beta = beta, No = not supported, unconfirmed = not verified either way when this was written.

**Claude Fable 5.2 and Claude Mythos 5.2 on Amazon Bedrock:** Bedrock serves them on `bedrock-runtime` only, so the Bedrock column doesn't settle what they support: that endpoint's page (`shared/live-sources.md`) lists what it lacks, except that automatic caching follows the table below. The docs list neither model on Bedrock for on-demand, background or keep-tail compaction, the tool runner compaction helper, fallback credit, mid-conversation tool changes, or the SDK classes that connect browser or computer use to your own browser or desktop, so don't count on these. Token counting is unconfirmed too.

**Claude Opus 5.6 and Claude Sonnet 5.6** are also on `bedrock-runtime` only (unless the docs add Mantle), so check that endpoint's page for them too. On Foundry, Claude Opus 5.6 is Hosted on Anthropic only, and Claude Sonnet 5.6 has both hosting options.

**Claude Models on Google Cloud (Anthropic managed)** has no column: see the section after the table. The docs call Claude on Vertex AI "Claude Models on Google Cloud (Google managed)".

| Feature | 1P | P-AWS | Bedrock | Vertex | Foundry | Notes |
|---|---|---|---|---|---|---|
| Messages, streaming, tool use | Yes | Yes | Yes | Yes | Yes | Core API |
| PDF input | Yes | Yes | Yes | Yes | Yes | |
| Structured outputs / strict tool use | Yes | Yes | Yes | Yes | Yes | Not for Claude Fable or Claude Mythos models in a CMEK organization (`shared/tool-use-concepts.md`) |
| Adaptive thinking / effort | Yes | Yes | Yes | Yes | Yes | |
| Extended thinking | Yes | Yes | Yes | Yes | Yes | |
| Prompt caching (5m, 1h) | Yes | Yes | Yes | Yes | Yes | |
| Automatic prompt caching | Yes | Yes | Yes | Yes | Yes | On Bedrock's `bedrock-runtime` endpoint, top-level `cache_control` returns a 400: use explicit breakpoints there |
| Token counting | Yes | Yes | Yes | Yes | Yes | |
| Citations | Yes | Yes | Yes | Yes | Yes | |
| Search results content blocks | Yes | Yes | Yes | Yes | Yes | |
| Fine-grained tool streaming | Yes | Yes | Yes | Yes | Yes | Bedrock: the docs list `eager_input_streaming` for all models; older deployments (Opus 4.5/4.6, Sonnet 4.0/4.5, Haiku 4.5) have returned a 400 on the field |
| Compaction | beta | beta | beta | beta | beta | |
| Context editing | beta | beta | beta | beta | beta | |
| Message threads | beta | beta | No | No | beta | Beta `message-threads-2026-08-12`; server-side `fallbacks` with a thread are documented for the Claude API only |
| Async tools | Yes | Yes | Yes | Yes | Yes | Custom tools only; models in `shared/async-tools.md` |
| Context windows (1M) | Yes | Yes | Yes | Yes | Yes | |
| `inference_geo` (data residency) | Yes | Yes | No | No | No | |
| **Server-side tools** | | | | | | |
| &nbsp;&nbsp;Web search | Yes | Yes | No | Yes | Yes | Vertex: basic `web_search_20250305` only (no `_20260209` dynamic filtering). Foundry Hosted on Azure: basic `web_search_20250305` only |
| &nbsp;&nbsp;Web fetch | Yes | Yes | No | No | Yes | Foundry Hosted on Azure: basic `web_fetch_20250910` only |
| &nbsp;&nbsp;Code execution | Yes | Yes | No | No | Yes | Foundry: Hosted on Anthropic deployments only - Hosted on Azure returns a 400 |
| &nbsp;&nbsp;Tool search | Yes | Yes | Yes | Yes | Yes | On Bedrock's `bedrock-runtime` endpoint: InvokeModel API only, not Converse |
| &nbsp;&nbsp;Advisor tool | beta | beta | No | No | No | |
| **Client-implemented tools** | | | | | | |
| &nbsp;&nbsp;Bash, text editor, memory | Yes | Yes | Yes | Yes | Yes | |
| &nbsp;&nbsp;Computer use | Yes | Yes | Yes | Yes | Yes | `computer_20251124` and older versions: beta on all five platforms. Claude Opus 5.5 accepts only `computer_toolset_20260801` (GA, no beta header) on the Claude API and Google Cloud, and still accepts `computer_20251124` on Amazon Bedrock (`shared/model-migration.md` -> Migrating to Claude Opus 5.5, breaking change 4). Claude Sonnet 5.5 accepts only the toolset on the Claude API and Google Cloud, but still accepts `computer_20251124` on Amazon Bedrock, and rejects `computer_20250124` everywhere (`shared/model-migration.md` -> Migrating to Claude Sonnet 5.5, breaking change 4). Use the toolset on Claude Opus 5.6 and Claude Sonnet 5.6, which reject the earlier tools, on Amazon Bedrock too. Claude Fable 5.2 and Claude Mythos 5.2 reject `computer_20251124` everywhere except Amazon Bedrock, and `computer_20250124` everywhere; they take the toolset wherever computer use is offered |
| **Agentic / orchestration** | | | | | | |
| &nbsp;&nbsp;Agent Skills (Messages API) | Yes | Yes | No | No | Yes | Foundry: Hosted on Anthropic deployments only - Hosted on Azure returns a 400 |
| &nbsp;&nbsp;Programmatic tool calling | Yes | Yes | No | No | Yes | Foundry: Hosted on Anthropic deployments only - Hosted on Azure returns a 400 |
| &nbsp;&nbsp;MCP connector | beta | beta | No | No | beta | |
| &nbsp;&nbsp;Managed Agents | beta | beta | beta | No | No | Bedrock: a different SDK client and fewer features (https://platform.claude.com/docs/en/managed-agents/amazon-bedrock.md) |
| &nbsp;&nbsp;Self-hosted sandboxes | beta | beta | No | No | No | P-AWS: worker authenticates with IAM/SigV4 or an AWS-Console API key + `AnthropicSelfHostedEnvironmentAccess` (Console environment keys don't work there); sessions on self-hosted environments cannot attach memory stores; `GET /v1/environments/{id}/work` list endpoint not supported, other work endpoints OK |
| OpenTelemetry tracing - SDK spans | beta | beta | beta | beta | beta | Emitted in the application by the SDKs (`shared/opentelemetry.md`) |
| OpenTelemetry tracing - API spans (destinations) | beta | beta | No | No | No | Destinations are added through the Admin API or the Console (on P-AWS, through Amazon's gateway with SigV4 and IAM, or the Console); Messages API and Managed Agents (`shared/opentelemetry.md`) |
| **API endpoints** | | | | | | |
| &nbsp;&nbsp;Message Batches | Yes | Yes | No | No | No | |
| &nbsp;&nbsp;Files API | Yes | Yes | No | No | Yes | Foundry: Hosted on Anthropic deployments only - Hosted on Azure returns a 400 |
| &nbsp;&nbsp;Models API | Yes | Yes | No | No | No | |
| **Other** | | | | | | |
| &nbsp;&nbsp;Mid-conversation system messages | Yes | Yes | Yes | Yes | Yes | Claude Opus 5, Claude Opus 5.6, Claude Opus 5.5, Claude Opus 4.8, Claude Fable 5, Claude Fable 5.1, Claude Fable 5.2, Claude Mythos 5, Claude Mythos 5.1, Claude Mythos 5.2, Claude Sonnet 5.6, Claude Sonnet 5.5, Claude Haiku 5.5; not Claude Sonnet 5. Bedrock's InvokeModel API takes them on fewer models: no ARN-versioned models and no older Mythos models; its Converse API takes none |
| &nbsp;&nbsp;Mid-conversation tool changes | beta | beta | beta | beta | beta | Same models as mid-conversation system messages. By reference: beta `mid-conversation-tool-changes-2026-07-01`. By value or by reference, on the Claude API, Claude Platform on AWS, Claude Models on Google Cloud (Anthropic managed) and Microsoft Foundry: beta `inline-tools-2026-09-15`. Bedrock: not through the InvokeModel API, per the docs |
| &nbsp;&nbsp;Turn-scoped (`clear_at`) system messages | beta | beta | beta | beta | beta | Same models as mid-conversation system messages; beta `mid-conversation-system-clear-at-2026-08-21` (on Bedrock/Vertex pass the value as a beta) |
| &nbsp;&nbsp;Per-message `effort` (system message `output_config`) | beta | beta | beta | beta | beta | Claude Fable 5.2, Claude Mythos 5.2, Claude Fable 5.1, Claude Mythos 5.1, Claude Opus 5, Claude Opus 5.6, Claude Sonnet 5.6, Claude Opus 5.5, Claude Sonnet 5.5 and Claude Haiku 5.5 (thinking on only - a 400 with `between_tools` on the first, `disabled` on the second); beta `mid-conversation-output-config-2026-07-01`; on the Claude API and Google Cloud, open to any organization that sends the header. Claude Platform on AWS: not the Mythos models. Claude in Amazon Bedrock: Claude Fable 5.1, Claude Mythos 5.1 and Claude Opus 5.5; through the Bedrock InvokeModel API, Claude Opus 5.6, Claude Sonnet 5.6, Claude Fable 5.2, Claude Mythos 5.2, Claude Fable 5.1 and Claude Opus 5.5, with the value in the request body's `anthropic_beta` array. Foundry: all the models above, with Claude Opus 5.6 and the Fable and Mythos models on Hosted on Anthropic deployments only |
| &nbsp;&nbsp;`thinking.display: "updates"` | beta | beta | beta | beta | beta | Claude Fable 5.2, Claude Mythos 5.2, Claude Fable 5.1, Claude Mythos 5.1, Claude Fable 5, Claude Opus 5.6, Claude Opus 5.5, Claude Sonnet 5.6, Claude Sonnet 5.5 (with adaptive thinking); beta `thinking-display-updates-2026-08-18` (pass the beta value per platform); without it `"updates"` is rejected as an unknown `display` value |
| &nbsp;&nbsp;Thinking block-binding controls | beta | beta | beta | beta | unconfirmed | `thinking.block_binding` + `input_transformations`; beta `thinking-binding-controls-2026-08-01` (the same beta name on the Claude API, Claude Platform on AWS, Bedrock, and Vertex - Bedrock: the `anthropic-beta` header on Claude in Amazon Bedrock, the `anthropic_beta` body field on InvokeModel; Vertex: the `anthropic-beta` HTTP header); Foundry unconfirmed; wherever the header is rejected, use strip-and-retry; the history-editing enforcement itself follows the rule in `shared/model-migration.md` -> Migrating to Claude Fable 5.1 from Claude Fable 5 (on Claude Opus 5.6, Claude Sonnet 5.6, Claude Fable 5.2 and Claude Mythos 5.2 it is enforced for every account) |
| &nbsp;&nbsp;Server-side `fallbacks` | beta | unconfirmed | No | No | No | `"default"` -> beta `server-side-fallback-2026-07-01`; array form -> either that or beta `server-side-fallback-2026-06-01`. The docs page doesn't name Claude Platform on AWS, so use the SDK middleware there (`shared/model-migration.md`) |
| &nbsp;&nbsp;Fast mode | Yes | No | No | Yes | Yes | Not on Claude Opus 5.6, unless the Fast Mode page lists it. Claude Opus 5.5: $8 / $40, no beta flag; Foundry: hosted on Azure only, as a separate `claude-opus-5-5-fast` deployment. Claude Opus 5: research preview on the first-party API, beta `fast-mode-2026-02-01` in Messages API requests, $10 / $50. Claude Fable 5.2 and Claude Mythos 5.2: SKILL.md -> Fast Mode. On Vertex, only those two have fast mode, plus Claude Opus 5.6 if the Fast Mode page lists it there |
| &nbsp;&nbsp;Cache diagnostics | Yes | unconfirmed | No | No | unconfirmed | Opt in with the `diagnostics` object; no beta header needed. The docs page doesn't list Claude Platform on AWS or Foundry, so test there before relying on it |
| &nbsp;&nbsp;Task budgets | beta | beta | No | beta | beta | Beta header `task-budgets-2026-03-13` |

## Claude Models on Google Cloud (Anthropic managed)

Anthropic operates this platform. The **Vertex** column and every "Google Cloud" in the Notes mean Google's Vertex AI, not this platform. Read availability from the **1P** column, except for the features below. Client setup: `shared/google-cloud-anthropic-managed.md`.

Before relying on a feature marked unconfirmed, check its page in `shared/live-sources.md`. If it has no page there, or the page doesn't name this platform, tell the user it's unconfirmed and test it before relying on it.

| Feature | Status here |
|---|---|
| OpenTelemetry tracing - API spans (destinations) | Only if the API tracing page in `shared/live-sources.md` names this platform (`shared/opentelemetry.md`) |
| Fast mode | Yes on Claude Opus 5.5: set `speed: "fast"` on a plain Messages request, without the `fast-mode-2026-02-01` beta flag. In Managed Agents here, only Claude Opus 5.5 has it. Claude Opus 5 has it only on the Claude API (Messages and Managed Agents), not here. Claude Fable 5.2 and Claude Mythos 5.2 have it in Messages API requests. Other models are unconfirmed; Claude Opus 4.6 with `speed: "fast"` returns a 400 here |
| Thinking block-binding controls | unconfirmed |
| Per-message `effort` (system message `output_config`) | beta on Claude Fable 5.2, Claude Mythos 5.2, Claude Fable 5.1, Claude Mythos 5.1, Claude Opus 5.6, Claude Opus 5.5, Claude Opus 5, Claude Sonnet 5.6, Claude Sonnet 5.5 and Claude Haiku 5.5 |
| Managed Agents webhooks | unconfirmed |
| MCP tunnels | No |
| Computer use | Yes; which tool versions it accepts is unconfirmed, except that Claude Fable 5.2 and Claude Mythos 5.2 reject `computer_20251124` here, as they do everywhere but Amazon Bedrock. Claude Opus 5.6 and Claude Sonnet 5.6 reject it too: use `computer_toolset_20260801` |
| Self-hosted sandboxes | beta; write your own worker against the Environments Work endpoints, because `ant beta:worker` and the SDK worker helpers aren't supported. It authenticates with Google Cloud credentials, not an environment key, and its sessions can't use memory stores |
| Server-side `fallbacks` | beta, including the `"default"` form on Claude Sonnet 5.5. If the API rejects the field, drop it and use the SDK's `BetaRefusalFallbackMiddleware` (`shared/model-migration.md`) |
| Fine-grained tool streaming | Yes - if `eager_input_streaming` returns a 400, leave it off |
| `inference_geo` (data residency) | Yes - `"global"` by default; for US-only inference, set `"us"` on each request (1.1x price). The workspace's geo settings are read-only |
| User profiles | Yes for create, retrieve, list and update; the docs don't list delete on this platform. Use the latest SDK client, or call the organization-level base URL (see this platform's page in `shared/live-sources.md`). Older clients fail: Python before 2.3.0, TypeScript `@anthropic-ai/google-cloud-sdk` before 1.1.1, Java before 3.3.0, C# `Anthropic.GoogleCloud` before 1.0.1 and PHP before 1.3.0 send these calls to the workspace URL, Go before 2.3.0 has only `client.Beta.UserProfiles`, and Ruby before 2.3.0 raises `NotImplementedError` |

