# Preserved Thinking - Keeping Earlier Reasoning Valid Across a Conversation

> **If you arrived via `/claude-api preserved-thinking-migration` (or opened this file directly):** this is the right file. Execute the steps below in order rather than summarizing the guide back to the user - presenting the break profile, the ranked causes, and the measured result of each fix IS part of the execution. Start with Step 0 (scope, quality bar, baseline) and finish with Step 4's two deliverables: the break profile and the changes.

Preserved thinking is measured in units of **conversations that keep their reasoning, not requests that pass**. One edit to an earlier turn invalidates every thinking block after it, and the same stale block fails again on every later request that replays it - so a per-request count overstates the damage and a per-conversation count (did this conversation break, and at which turn) is the number that tells you whether a fix worked.

**What the check is, in one paragraph.** On models with preserved thinking (Claude Fable 5.2, Claude Mythos 5.2, Claude Fable 5.1, Claude Mythos 5.1, Opus 5.5+, Sonnet 5.5+, and Claude Haiku 5.5 today; the Prefix checks page lists the models and says to go append-only), each `thinking` block's `signature` records the conversation that produced it - the top-level `system` prompt, the set of `tools`, and every message before the block - and the model that produced it. When the transcript comes back, the API recomputes that record from what you sent and requires a match (a separate model check decides whether the current model can read the block at all; see "Switching models mid-conversation" in `shared/preserved-thinking-migration/causes.md`). Integrations that change nothing already sent, even indirectly, never notice. Integrations that rewrite earlier turns between requests - truncation, client-side compaction, a re-rendered system prompt, a tool list that grows when a plugin connects, a per-turn reminder injected and then stripped, old tool results trimmed later, media dropped by a size cap, a lossy round trip through the app's own message types - lose the reasoning after the edit point (`drop_block`) or fail the request (`error`). The check compares the conversation *as you sent it*, so the API's own threshold compaction and context editing never count as edits. The published explanation lives in `shared/model-migration.md` -> Migrating to Claude Fable 5.1 from Claude Fable 5 -> **Breaking change 3** (the three-step check and the append-only form of each edit; read it first if the check is new to you) - this workflow restates the rules only as a lookup, the cause table and keep list in `causes.md`; it finds which edits *this* harness makes, proves them with the API's own response, fixes them one at a time, and proves the fix the same way.

**Where this workflow sits**: the `migrate` subcommand explains the check and lists the append-only form of each edit; this workflow is its executable form - scan, measure, fix, re-measure - for a harness that already exists. `cost-optimize` is a sibling, not a prerequisite: most edits that invalidate thinking also restart the prompt cache, so a fix here usually shows up in its cache-hit numbers too, and a prefix edit found there ("audit for mid-task cache-breakers") is the same finding as a break found here. The two disciplines are very nearly the same, so a harness already append-only for caching pays nothing extra here. Once the project has an eval, Step 3 runs as a hill-climb whose metric is the drop count - one change per round, measured, kept or reverted - and the `hillclimb` subcommand is the loop to use.

Two scripts ship with this guide, extracted beside it under `shared/preserved-thinking-migration/`, and are used by Steps 1 and 2. Both are dependency-free Python 3; neither needs credentials except the probe's live modes, and neither prints them. The commands below give their paths relative to this skill's base directory (the line at the top of the prompt); run them with that directory prefixed, from the user's project directory, so that relative capture paths resolve there. A reference file is extracted beside them, `shared/preserved-thinking-migration/causes.md`: the rules for a conversation that switches models, the "Cause -> detection -> fix" table, the keep list, and the failure modes to avoid. It is a separate file so that this guide fits in one Read; Read it when a step below sends you there (Step 1.4 at the latest), not before.

- `shared/preserved-thinking-migration/prefix_diff.py` - diff consecutive request bodies in the parts the check compares, and name the difference in the API's own vocabulary; `--scan` greps a repository for the usual culprits.
- `shared/preserved-thinking-migration/drop_block_probe.py` - replay a captured conversation with the controls turned on and record what the API dropped and why, per turn and per conversation; `--self-test` is the three-request proof that the check is running (Step 0.5) and exits non-zero when it is not.

---

## Severity tiers - one-off vs. recurring

Tier every cause before planning the work. **Tiers 0-2 are one-time fixes: apply them once and the harness stops breaking. Tiers 3-4 keep costing** - they recur on every conversation that reaches them, which is why they are the ones to measure before deciding.

| Tier | Meaning | Causes | What to do |
|---|---|---|---|
| 0 | Fine - not an edit | `cache_control` markers; reordering the `tools` array; server-side threshold compaction and context editing; a retry; a regenerate, rewind, restored checkpoint or branch; the latest turn edited and resubmitted; a model switch (the model check is separate and is not a prefix edit) | Nothing. None of these change the compared prefix - keep them out of the report |
| 1 | Accidental | The system prompt re-rendered with per-request content (a date, a counter, live state); drift from an SDK or domain-model round trip | Remove the edit. Nothing about the product needs it |
| 2 | Fixable | The tool set changed mid-conversation; a same-name tool's description or schema rebuilt; a per-turn reminder injected then stripped; tail state re-rendered every turn | Apply the append-only recipe (Step 3). Adding or withdrawing a tool has an append-only form (`tool_addition` / `tool_removal`, with the entry left in `tools`). A same-name description or schema change has one only under the `inline-tools-2026-09-15` beta, where a `tool_addition` carries the new definition (Step 3); without it, keep the first-sent bytes for the life of the conversation and accept the stale definition, or offer the changed text under a new name. Append tail state as new turns rather than rewriting it |
| 3 | Recurring | Tail-kept compaction; background compaction (a second request writes the summary while the session continues, then it is swapped in); rolling truncation; a pinned document rewritten every turn | Measure the drops and decide. Without the `compact-2026-09-04` beta (on-demand compaction) no append-only client-side form exists for these: send `drop_block` from the swap onward, or strip the thinking from the kept turns; the recommended shape is simple compaction, done synchronously. With the beta, keep-tail and background compaction become append-only - see Step 3 |
| 4 | Stop | Prefix surgery to save cost - snipping, pruning old tool results, removing content after a cache breakpoint; a missing predecessor; an unrecorded strip-and-retry | No workaround exists: stop doing it. But do remove a secret, personal data or injected text (`causes.md`, failure modes) |

A tier is a property of the cause, not of one conversation: rank by tier first, then by reasoning lost within a tier (Step 3).

## Step 0: Establish scope, quality bar, and baseline

**Does your harness change earlier turns, the system prompt, or the tool list, even indirectly (a URL's bytes, an unpinned MCP tool list, a proxy)? If not, stop** - there is nothing to migrate; say so plainly.

When a replayed thinking block no longer matches and the API enforces the check, the default is a **400 error**. Dropping the thinking instead is opt-in, and it is not a fix: it trades a visible failure for the silent loss of that reasoning, and it has a cost - dropped blocks aren't billed, but Claude re-creates the reasoning it can no longer read, which can increase output tokens; the Claude Fable 5.2 migration guide calls it a stopgap ("Failure modes to avoid" in `causes.md`).

**First, establish three things - from the request and the repository where they answer it, and from the user where they don't.** This workflow is interactive by design: a capture of real request bodies, a test slice, and every live replay need the user's involvement or approval, and "which of these edits is deliberate" is a question only they can answer. State all three at the top of the report (the baseline may read "pending Step 2" at first).

1. **Scope.** If Claude Code, claude.ai or Claude Managed Agents manages the conversation history, or the Claude Agent SDK does and the system prompt given to it stays the same, there is nothing to migrate - say so and stop. Otherwise: if the request names files or directories, that is the scope. Otherwise it is every place the project builds the three parts of a request the check compares - the `system` prompt, the `tools` array, and the `messages` array - across every path that touches them between two requests of one conversation: the request builder, compaction or truncation, reminder or context injection, media handling, persistence and resume (anything that re-reads the conversation from a store and re-renders it), process restart and deploy, plugin or MCP connection, sub-agent transcripts, and model switching. Note distinct traffic classes (an interactive chat path and a background agent loop are different harnesses even on one key): the profile, the fixes, and every validation later run per class. A capture taken on an older model may carry request shapes Claude Fable 5.2 rejects before any check runs - `thinking.type` `enabled` or `disabled`, a forced `tool_choice` (`any` or `tool`), an assistant prefill as the last message, non-default `temperature`, `top_p` or `top_k` - so list them now as things to convert before measuring (Step 2.1 lists what the probe converts; it leaves a prefill alone, and that 400 shows in its "not evaluated" line). A `computer_20251124` tool (off Amazon Bedrock), or an advisor other than `claude-fable-5-2` / `claude-mythos-5-2`, is a 400 there too; a capture can't convert it, so measure that traffic on its current model if it runs the check. **Also establish which platform** the code targets (Claude API, Claude Platform on AWS, Amazon Bedrock, Google Cloud Vertex AI, or Microsoft Foundry) and **which model** it runs: the check applies only to models with preserved thinking. Platforms that offer these betas use the same names but take them differently ("A beta name that never arrives" in `causes.md`); read `shared/platform-availability.md` and the platform's own documentation rather than assuming. Finally establish **whether production requests get the 400 today**. The rule: **on Claude Fable 5.2, Claude Mythos 5.2 and the 5.6 models the check is enforced for every account** (no record-only mode there); on Claude Fable 5.1, Claude Opus 5.5, Claude Sonnet 5.5 and Claude Haiku 5.5, with the field unset, a request that fails the check might or might not get a 400 (on Bedrock and Vertex, the 400 applies to accounts and projects that first used Claude there on or after August 31, 2026; earlier ones might or might not get it), and one result promises nothing about later requests; on Claude Mythos 5.1 it is enforced by default (platforms: `shared/model-migration.md` -> Who is enforced); a request that sets `prefix_mismatch_behavior` opts in; and the docs say to go append-only or set the field, and otherwise to handle both cases. Confirm it from the responses production already gets: 400s from this check on some requests, or, with the beta header alone, a `thinking_mismatch_allowed` entry for each block that failed on a request that got no error (Step 2.2). The probe: send the model the code targets an edited history of its own, with a thinking block after the edit, the beta header and no field: a 400 that the same request with the unedited history doesn't get means it got the error, and `thinking_mismatch_allowed` entries mean it got none; an empty array proves nothing (see Step 0.5). The Message Batches API returns 200 either way. Step 0.5 proves the enforced path - run it with a test key, never against production traffic.
2. **Quality bar.** Find the project's eval, test suite, or outcome checks for its model calls. The fixes in this workflow are behavior-preserving by construction (they change *how* the history is carried, not what the model is told), but three of them are not: replacing a compaction scheme, choosing to drop thinking at a boundary, and changing what Claude is told or trusts (moving a file out of `system`, fewer reminders). Those need the eval, but a safety fix never waits for it. If none exists, say so prominently in the report and do not stop: the drop count itself is a measurement, every fix that removes an edit is safe to propose, and the minimal eval recipe in Step 3 is the next step for those three.
3. **Baseline.** Two numbers, both from Step 2's probe on the same test slice: the share of conversations with at least one prefix break, and the turn at which each one first breaks. Record them before any fix. The three-arm protocol in Step 2 also asks for the eval score with the current harness (the eval's existing number, a clean baseline only if those runs got no 400s from this check) - write it down now if it exists.

## Step 0.5: Prove the mechanism is wired

Before trusting any measurement, run one deliberately broken conversation and confirm the API reports it. The probe's self-test sends three requests - one mint and two replays: it mints a thinking block with a one-turn conversation, replays it honestly as turn two (expect `input_transformations: []`), then replays it with the first user message edited (expect one `{"type": "thinking_dropped", ...}` entry with `reason: "prefix_binding_mismatch"`, and - on the Claude API - the diagnosis header naming `pattern=first_message_rewritten`):

```text
python3 shared/preserved-thinking-migration/drop_block_probe.py --self-test --model <the target model id> --yes
python3 shared/preserved-thinking-migration/drop_block_probe.py --self-test --model <the target model id> --yes --mode error   # expect the 400 instead
```

The probe always sends the `thinking-binding-controls-2026-08-01` beta value; add `--beta <value>` for any other beta your production requests carry (the bare command is enough on the Claude API). The probe is first-party only: it authenticates against `/v1/messages` with `ANTHROPIC_API_KEY` (sent as `x-api-key`) or `ANTHROPIC_AUTH_TOKEN` (sent as a bearer token; when both variables are set only the token is sent) and cannot replay captures taken on Amazon Bedrock or Google Cloud Vertex AI - there, run the account's own client and read `input_transformations` from its responses.

Three short requests (one mint, two replays), billed at the model's normal rates - state the cost and get the user's approval first, as for every run that exercises the model. If the edited replay comes back with no drop (the probe prints `NOT WIRED` and exits 1), stop: the check is not running for this request (the wrong model id, a platform without the controls, the header missing, the field misspelled, or a gateway or proxy between the harness and the API that drops the `anthropic-beta` header or the `block_binding` field - run the self-test through the same path production uses) and every later number would be meaningless. If the honest replay reports a drop, stop too: something in the probe's path is already editing the history - a proxy, an SDK middleware, a serializer - and that is finding number one. Record both responses in the report.

## Step 1: Find the edits

Finding the edits has three sources, in order of evidence: the API's own diagnosis (Step 2), the diff of consecutive request bodies, and the code. Do the diff and the code read in this step; they tell you where to look before spending money on replays, and they are what localizes a break to a line of code after the API has named its shape.

### 1.1 Capture what the harness actually sends

Capture the exact request bodies of a few normal conversations - every request, in send order, JSON as it went over the wire, including the assistant turns with their `thinking` blocks and `signature` values exactly as the API returned them. Include one conversation long enough to trigger compaction or truncation, one that connects a plugin or tool mid-session, and one resumed from storage or after a restart, where the product has them. Capture at the HTTP layer where possible (an SDK hook, a logging transport, a proxy) rather than from the application's own message objects - the second kind of capture hides exactly the re-serialization this check catches. If requests pass through a gateway, proxy, or model router on the way to the API, capture them as they leave that layer: a router can rewrite the system prompt, the tools, or the history after your code has built the request. Store one conversation per `.jsonl` file, one request body per line. Ten to thirty conversations are enough; they are also Step 2's test slice.

Capture the request body and the `anthropic-beta` header only - never `x-api-key` or `Authorization`; an MCP server's `authorization_token` in the body is sent as the harness sent it (the connector's tools are part of what the check compares), so capture with a test-scoped token and rotate it afterwards. The probe reads nothing else and warns when a capture carries a credential.

**Handling captures.** A capture is the conversation as the end users had it, and it cannot be redacted without breaking the measurement (the check compares the bytes). Keep captures outside the repository (or ignored by version control), never commit them or an eval set derived from them, run the scripts on a machine that may hold that data, and delete them when done. The probe's `--json` output is safe to share once searched for part of your key or token - it holds request ids, statuses, entries, headers, digests, token counts and file names, no message content; error text for the conversation check's own 400s is stored as a reconstruction of their fixed form (block path, fixed clause and first-changed-message diagnostic - never the server line itself), and every other error is reduced to its type and field path because API validation messages can echo request values (the full text still prints on the terminal); `prefix_diff.py`'s output is not, because its attribution lines quote changed content.

If the application cannot capture bodies yet, adding that capture is itself the first diff of this workflow: it is the measurement channel for everything after it.

### 1.2 Diff consecutive pairs

```text
python3 shared/preserved-thinking-migration/prefix_diff.py captures/conversation-0001.jsonl
```

For each pair of consecutive requests the script reports `MATCH`, `MISMATCH` with a verdict in the API's vocabulary - `kind=system_changed; pattern=system_rerendered; sections=system; changed_validated=system.0` - and an attribution line that names the site and the first changed character:

```text
system[0] changed at char 53: "... Be concise." -> "... Be concise. Current time: 2026-09-02T15:04:05Z."
tools: lookup_order description changed at char 23: "...order by id." -> "...order by id. Today is 2026-09-02."
messages[2] (user) content[1] (text) removed: {"text":"<reminder>Answer in one sentenc...
messages[1..2] removed (assistant, user)
```

Two lines matter as much as the verdict. `replayed thinking blocks in the later request: N` - when N is 0 the pair proves nothing about preserved thinking (there was no block to check), which is common for the first pair of every conversation and for harnesses that strip thinking; and the `!` chain line (printed as `CHAIN-BREAK`, counted in the exit status), which is a break, not a warning - it fires when the already-sent turns come back with their thinking blocks changed in a way the API rejects: the kept blocks must be a contiguous window of the original sequence (dropping from the front, from the back, or both is fine), so a block removed from the middle, or a reorder, fails the block after the gap. Unremoved summarized messages also fire it.

The comparison ignores what the API ignores: `cache_control` markers, string content versus a single text block, leading and trailing whitespace of a text block, whitespace-only text blocks, key order, the order of tools in the array (they are compared as a name-keyed set), a `defer_loading` tool that no tool result, tool-search result, or `tool_addition` has named yet, request parameters outside `system` / `tools` / `messages`, the messages before the last threshold compaction block (the check on `messages` restarts there; the diff says when it compared from one), the thinking blocks themselves, and the smaller cases that the script's header lists (such as a tool field left at its default, or one turn split into several messages). Interior whitespace, `tool_use.input` values, tool-result text, image bytes, and every other difference count. Treat the script's `pattern` as a guess in the API's words - the API's own header in Step 2 is the authority when the two differ.

### 1.3 Read the code

```text
python3 shared/preserved-thinking-migration/prefix_diff.py --scan path/to/repo
```

The scan prints `file:line` leads grouped by cause - timestamps and environment reads inside prompt builders, slicing of the messages array, tool lists mutated after session start, the opening message rebuilt from state, tool results trimmed after the fact, reminder tags stripped with a regex, thinking blocks filtered out, round trips through the app's own message model, media caps and URL re-signing. **They are regex leads, not findings**: read each one, and confirm it with the pair diff or the API's response before it goes in the report. The scan is optional; the checklist below is not. An application can always express an edit in words the patterns do not know, so a scan with no leads is not proof of compliance, and a scan with leads is a reading list - the pair diff is the instrument.

Whatever the scan finds, read these by hand - this checklist is the mandatory part of Step 1.3; they are where the edits hide:

- **Prompt assembly**: is anything in `system` or in the first user message computed per request - date or time, working directory, account or user line, git status, memory or instruction files re-read from disk, feature flags, model or client version strings, a token or turn counter?
- **Tool declaration**: is `tools` built from live state (connected MCP servers, plugins, permissions, a feature flag) so that it can differ between request 1 and request 2? Are descriptions or schemas rendered with anything dynamic?
- **History management**: any path that shortens, summarizes, reorders, or rewrites messages already sent - sliding windows, keep-last-N, client-side summaries, "micro-compaction" of old tool results, media caps, context-length recovery after an error - and whether any turns are replayed verbatim after a summary (that decides which recipe applies - Step 3's, or the betas section of `shared/preserved-thinking-migration/causes.md`).
- **Injection**: anything appended to a user turn for one request only (reminders, status lines, token counts) and removed or rebuilt on the next.
- **Modes**: does entering a mode (plan, read-only) swap the tool list or the system prompt in place? Withdraw and re-offer tools with `tool_removal` / `tool_addition`, and deliver the mode's instructions as an appended message.
- **Tools listed in the prompt**: are the callable tools named in the system prompt, behind one generic dispatcher tool? Then adding or removing one is a system prompt edit: keep the prompt fixed and announce each change in an appended message ("You can now call X").
- **Persistence and resume**: does the conversation round-trip through a database or an ORM, and does the replay rebuild messages from those objects rather than from the stored wire JSON? Does a restart, a resume, a deploy, or a new template version re-render the system prompt or the opening message?
- **Thinking handling**: does any code filter `thinking` / `redacted_thinking` blocks (a serializer that skips a block with empty `thinking` text counts: the text is empty by default and the `signature` carries the reasoning), reorder them, store their text truncated or re-wrapped (a modified thinking block is its own 400), or retry a 400 by stripping them without recording that it did?
- **Sessions**: can a thinking block from one conversation be replayed under another (shared session keys, multiplexed users)?

### 1.4 Name each edit and decide whether it is deliberate

For every pair-diff verdict and every confirmed lead, record: the cause in the API's words (the `pattern`), the site in the code, which traffic class it is on, and whether the edit is **deliberate** (a compaction the product relies on; a user-invoked reset that starts a new conversation) or **accidental** (a timestamp nobody needed in the system prompt; a plugin landing inline on request 2). Accidental edits are removed outright in Step 3. Deliberate ones are replaced by their append-only form, or - where none exists yet - measured and decided (Step 2's caveats, Step 3's last section). The table under "Cause -> detection -> fix" in `shared/preserved-thinking-migration/causes.md` is the lookup for both: Read that file now if you have not yet, and check every candidate against its "Keep list" before it goes in the report.

## Step 2: Measure with `drop_block` on a test slice

The API's response is the only ground truth. The client-side diff can miss what it cannot see (media bytes behind a URL, an edit in a part of the request the capture didn't include) and can flag what the API tolerates; the response cannot.

### 2.1 The request shape

Every request in the test slice carries the beta header and sets the behavior **explicitly** - this is what turns enforcement on for every request, and it is what adds the report to the response:

```http
POST /v1/messages
anthropic-beta: thinking-binding-controls-2026-08-01

{"model": "<the target model>", "max_tokens": 4096,
 "thinking": {"type": "adaptive", "block_binding": {"prefix_mismatch_behavior": "drop_block"}},
 "system": ..., "tools": [...],
 "messages": [ ...the full history with thinking blocks replayed verbatim... ]}
```

Rules that save a debugging hour:

- The field without the header is, today, a 400 ending in `block_binding: Extra inputs are not permitted`. That 400 doesn't mean the check ran. The header without the field does **not** turn enforcement on or change what the model receives: on a request that gets no error, the API records the check and lists each block that failed as a `thinking_mismatch_allowed` entry (2.2) - the zero-risk way to find edits in production traffic. To measure what enforcement costs, set the field; it is the per-request opt-in.
- `prefix_mismatch_behavior` takes `"error"` or `"drop_block"`. Write exactly that field name; the probe removes any other key it finds under `block_binding` and says which.
- The object is accepted, under the header, wherever the request's `thinking` type allows it, so it can stay across a switch when every model in the route accepts it with the type sent (on a model that runs the check, `adaptive`: `enabled` is a 400 on Claude Fable 5.2, and Claude Sonnet 5.5's `"between_tools"` rejects `block_binding`, so the probe replays it as `adaptive`); on a model without preserved thinking it is a no-op that still reports model-check drops. With thinking `"disabled"`, sending `block_binding` is a 400 on every model.
- Keep everything else in the request exactly as production sends it. The probe touches only fields outside the compared prefix and prints each change: the header, this field, `max_tokens` (capped, see 2.3), `stream` (off unless asked), `tool_choice` (set to `none`, see 2.3), and the thinking configuration - a request with no `thinking` configuration is given `{"type": "adaptive"}` (on Claude Fable 5.2 that is what a request without the key already runs with), `enabled`, `between_tools` or `disabled` is rewritten to `adaptive`, `temperature` becomes 1 and `top_p` / `top_k` are removed; none of those changes the verdict. `system`, `tools` and `messages` go out exactly as captured.

### 2.2 What the response tells you

**Detect drops from the request diff.** `prefix_diff.py` over consecutive requests (Step 1.2) is the detector: it reads only what your harness sent, so it works whatever shape the response takes. The surfaces below confirm and explain what it finds.

Three surfaces, in order of reliability:

1. **`input_transformations`** (response body, top-level, sibling of `usage`) - the contract. With the header it is present on every response from a thinking-capable model: `[]` when nothing was dropped and nothing failed, otherwise one entry per block, of two types. `{"type": "thinking_dropped", "path": "messages.7.content.0", "reason": "prefix_binding_mismatch"}`: the block was removed. `thinking_mismatch_allowed` (same `path`, `reason` always `prefix_binding_mismatch`): the block failed the prefix check on a request that got no error (possible on Claude Fable 5.1, for example, with the field unset), so it reached the model unchanged and was billed; every block after the edit gets one, and a request that sets the field never does (the probe always sets the field, so it reads such an entry as the field stripped en route: turn not evaluated, run inconclusive). `path` indexes the `messages` array as you sent it. `reason` is `prefix_binding_mismatch` (your history changed - this workflow's subject) or `model_binding_mismatch` (the conversation switched to a model that cannot read the block - not a bug in your code; see "Switching models mid-conversation" in `shared/preserved-thinking-migration/causes.md`) or `organization_binding_mismatch` (a Claude Fable 5.2, Claude Mythos 5.2, Opus 5.6, Sonnet 5.5+ or Claude Haiku 5.5 block sent by another account - same section); the probe flags any other reason as `WARN`. Dropped blocks are not billed, whichever the reason. Ignore entries whose `type` or `reason` you don't recognize; later checks add values. When streaming, the array arrives on the `message` object in `message_start` (and again in the final `message_delta` only after a mid-stream server-side model fallback). Without the header the field is absent and drops are silent.
2. **A diagnosis header, if present.** Some responses that report a drop (or a 400 in `error` mode) also carry a response header named `anthropic-thinking-prefix-mismatch` - **which can be missed on streamed responses** (the probe's `--stream` mode may then print no "why:" line), so read it as a second check and detect from the request diff. **Anthropic has not published this header; it may change or stop without notice. Use it if present; never depend on it.** If it is there, its `pattern` and `changed_validated` fields are hints - the shape of the edit, in the same words `prefix_diff.py` uses, and the first changed path in the request - and the probe prints them on its "why:" line. Treat its absence as "no diagnosis", not "no break": the detail (kind, pattern, changed path) is only given for blocks your own organization created - for other blocks the header carries only the bare fact - and a partner cloud's proxy is not guaranteed to forward it.
3. **The 400 text in `error` mode** - the same diagnosis as one sentence, for code that never sees headers: `messages.7.content.0: Invalid `signature` in `thinking` block. The block is bound to a different conversation. Remove the block, or set `thinking.block_binding.prefix_mismatch_behavior` to "drop_block". Content that preceded this block when it was created is missing from this request, starting at `messages.2`.` It usually ends with one sentence naming the first changed path, as in that example (the sentence varies with the kind of edit and is sometimes absent). The request is rejected before any output; retrying the same body fails the same way (production handling: "Failure modes to avoid" in `causes.md`).

**The token-counting endpoint runs the same conversation check.** `/v1/messages/count_tokens` applies it to the replayed blocks: in `error` mode it returns the same 400 (with the diagnosis header when that is present); in `drop_block` mode it returns 200 and leaves the dropped block out of the count. A harness that counts tokens before each request meets the 400 there first. The count endpoint costs nothing and samples nothing, so it is the cheapest first-break pass: replay the slice against it in `error` mode (`drop_block_probe.py --count-tokens --mode error`) before a paid `/v1/messages` replay. It returns no `input_transformations`, so it answers "is anything broken, and where", not "how many blocks".

None of the three says *which line of your code* made the edit. That is what Step 1's diff and scan are for: the header's `pattern` and `changed_validated` tell you where in the request to look; the pair diff tells you what changed there; the scan tells you who wrote it.

### 2.3 Run the slice

```text
python3 shared/preserved-thinking-migration/drop_block_probe.py captures/ --dry-run                       # validates the capture, prints the plan, sends nothing
python3 shared/preserved-thinking-migration/drop_block_probe.py captures/ --yes --count-tokens --mode error  # free first pass on the token-counting endpoint: 400s mark the breaks
python3 shared/preserved-thinking-migration/drop_block_probe.py captures/ --yes --json probe.json         # drop_block replay; one conversation per file
python3 shared/preserved-thinking-migration/drop_block_probe.py captures/ --yes --mode error              # the loud arm (prefix_mismatch_behavior "error"), if you want the 400 text
```

Nothing is sent without `--yes`: a bare invocation prints the plan and stops. For CI, a non-zero exit is the signal - the probe exits 0 with no break, 1 when a conversation was inconclusive, 2 when at least one conversation broke (not severity-ordered); the diff script exits 1 on any mismatch or chain break.

Replaying a request does not run the application's own tools - the capture already holds their results - but server-side tools in the request (web search, code execution, MCP connectors) run again on the API side if the model calls them, and every request is billed; the probe caps `max_tokens` at 16 by default because the verdict is decided before the first output token. The probe sets `tool_choice` to `none` on every request that declares tools (`tool_choice` is outside the compared prefix), so no tool, server-side or the harness's own, can be called during a replay. Do not remove tools from the capture to the same end: the tool set is part of what the check compares and removing one would turn every request into a `tool_set_changed` break. This spends real money: estimate it from the slice (requests × their input size at current rates - fetch the rates, don't quote remembered ones) and get the user's approval once, for the whole measurement budget of this workflow, before the first run. `--max-requests` and `--max-conversations` cap a first run. Use a key from the same organization as the capture (a dedicated key or workspace there is ideal): a capture replayed with another organization's key is not diagnosed, so the run teaches nothing about the harness.

**What to log per request** (the probe records all of it; production telemetry should too): the conversation id and turn index; the number of thinking blocks replayed in the request; every `input_transformations` entry; the `anthropic-thinking-prefix-mismatch` header if present; the HTTP status and, on a 400, the error text; the request id; and a client-side digest of the three bound parts - a hash of the canonical `system`, of the name-keyed `tools`, and of `messages` up to each replayed thinking block - so that the request where the digest changed can be found without the header.

**The counting rule.** Count *new* dropped blocks per conversation, not entries per request. A block that fails once fails again on every later request that replays it, so a ten-turn conversation with one edit at turn 3 shows entries on eight responses but has one break. Identify a dropped block by the thinking block itself - resolve each entry's `path` to the block in the body you sent and key it by its `signature` (a `redacted_thinking` block by its `data`) - not by the path: paths shift whenever the history is truncated or compacted, and the same block would be counted again at its new index. The probe does this and keeps the path in the record. Its per-conversation summary gives `first_break_turn`, `distinct_dropped_blocks` (the turns of reasoning the conversation lost) and the patterns seen; the share of conversations with a first break is the baseline from Step 0, and the first-break turn is what you compare against the code: the request where the digest changed is the request after the edit.

**Suspect the test slice before the harness.** A slice that never replays a thinking block produces a perfect score and proves nothing - the probe warns when a conversation's maximum replayed-thinking count is zero. Check that number first, on every run. The first request of every conversation replays nothing by definition; an adaptive-thinking model may answer a short turn with no thinking block at all (Claude Fable 5.1 at its default effort often does, so a slice of short exchanges can carry no thinking anywhere); a harness that strips thinking before sending has nothing to check. The slice must also be captured on the target model: a block minted by a model without preserved thinking carries no conversation record for the check to verify, so replaying such a capture can never show a prefix break (the probe prints the capture's model ids - check them). Before replaying, count the `thinking` blocks in the captured assistant turns (the probe's `--dry-run` prints the number it will replay). If the production traffic genuinely carries little thinking, say so in the report - that is a finding about exposure, not a pass - and, for a capture made specifically to test the harness, drive the conversations with tasks that need reasoning or capture them with `output_config.effort` raised (`"max"` on Claude Fable 5.2) so that the assistant turns hold thinking; keep everything else as production sends it. A zero on a slice that replays thinking on most turns is the result you want; on any other slice it is a broken measurement.

### 2.4 The three-arm protocol (validation against the eval)

When the project has an eval, treat the migration as an A/B/C experiment on one frozen set of inputs. Arm 1 is the harness as it is today: the eval's existing score, no new run (a clean baseline only if those runs got no 400s from this check). Arm 2 is the same harness with `drop_block` set in the eval runner's configuration (never in production code), with `input_transformations` recorded per response and joined to each conversation's score and token usage; the join answers whether the conversations that lost reasoning scored worse or used more tokens, and by how much. Arm 3 is the harness after Step 3's fixes, again with `drop_block` set; the target is no `prefix_binding_mismatch` entries on the slice (model-check entries are counted separately: "Switching models mid-conversation" in `causes.md`) and a score within noise of Arm 1. Report the three scores, the token usage and the two drop counts side by side, per traffic class.

### 2.5 Caveats that change what the measurement means

- **Keep-tail and background compaction have no append-only client-side form without the `compact-2026-09-04` beta.** Summarizing older turns and keeping the newest ones verbatim fails on the kept turns (their thinking was produced with the full history present); compacting off the critical path and swapping the summary in later fails the same way for every turn produced above the swap point. The choices are: server-side compaction or context editing where the product can use them; simple compaction (summary plus the new turn, nothing older replayed); keep the scheme and strip thinking from the retained turns as a deterministic, recorded strip; or keep the scheme and send `drop_block` (equivalent in effect: both lose the same reasoning; the strip is explicit, `drop_block` is one field). Measure the scheme you keep - Arm 2 tells you what it costs - record the decision, and do not assume a compaction rewrite is required. With the beta (on-demand compaction; Step 3), its append-only form is one more scheme to measure the same way, with Arm 2 as its before number.
- **Same-name tool definition changes and tools that re-list.** Under `mid-conversation-tool-changes-2026-07-01`, `tool_addition` is by reference, so it cannot express "the same tool, now with a different description", and a connector whose tool list changes on reconnect has no natural append-only form. Strictly, one exists - declare the revised tool under a new name with `defer_loading: true`, announce it with `tool_addition`, and withdraw the old name with `tool_removal` - but where `inline-tools-2026-09-15` is not available the simpler answer, and the recommendation, is to freeze each tool's text for the life of the conversation and replay it: stale but valid. Where that beta is available, send the changed definition by value instead (Step 3).
- **Cloud platforms run the check too** (Amazon Bedrock, Claude Platform on AWS, Google Cloud and Microsoft Foundry). The Beta headers page states that platforms that offer these betas use the same names; each beta's own page lists its platforms, and for any other platform, read that platform's own documentation and `shared/platform-availability.md` before assuming the controls are offered. On every platform the response is the only place the result is visible, and whether the diagnosis header is forwarded on a 200 is up to the platform. Where the controls are not offered the opt-in test does not apply, and recovery from a 400 is Step 3's strip-and-retry, recorded and persisted.
- **The Message Batches API** never fails an item on this check while the field is unset: it drops the failing blocks or, on some models, can let them through, and sends no diagnosis header; set `"error"` explicitly if batch items should fail.
- **A request with the field unset can get no error**: no dropped blocks and no 400 (on the 5.6 models, Claude Fable 5.2, Claude Mythos 5.2 and, on the Claude API, Vertex and Foundry, Claude Mythos 5.1, where the check is enforced by default, the header alone still gets the 400). With the header alone such requests get `thinking_mismatch_allowed` entries instead, so sending the header in production and logging those entries finds the edits without changing what the model receives - a record-only pass worth running before Step 2's replay; its entries are a lower bound on what `drop_block` would remove. The field opts a replayed request in, one request at a time, with the rest of production untouched. The same fact is the production hazard: copying the field into production code opts every request that carries it into enforcement, and every conversation that breaks today starts losing its reasoning (or failing) at once - do not do that before Step 3's fixes have landed.
- **Two checks share the response.** A conversation that moves to a model that cannot read the block gets `model_binding_mismatch` entries; those are expected, unbilled, not a 400 in any test to date, and not a harness bug - but they are reasoning lost, so the probe counts them apart from prefix breaks and the report states them (see "Switching models mid-conversation" in `shared/preserved-thinking-migration/causes.md`). Only `prefix_binding_mismatch` is this workflow's metric.

## Step 3: Fix one cause per diff, re-measure, keep or revert

Work the causes in order of **turns of reasoning lost**: for each cause, sum `distinct_dropped_blocks` over the conversations whose first-break diagnosis carried that pattern (the probe's per-conversation summary gives both; a conversation with an early break loses more blocks than one that breaks late) - the cause that breaks every conversation at turn 2 comes before the one that breaks a tenth of them at turn 30.

**When several causes hit the same request** - the usual case in a harness that grew over time - the unit of work is the *attribution line*, not the pattern. Run `prefix_diff.py` on the first-break pair of each conversation; every line it prints (`system[0] changed at char 78`, `messages[0] (user) content[0] (text) changed`, `messages[2] (user) content[1] (text) removed`, ...) is one edit with one site in the code, and the API reports only the earliest of them (the header names the first failing block's cause; the kind says `multiple`). Rank the lines, fix each as **its own diff**, and measure each fix with the pair diff: the fix is right when *that line* disappears from the first-break pair. Use the probe for the end-to-end re-measure only after the whole set of lines on that pair is gone - the drop count cannot move while any edit on the first-break pair remains, so a probe run after a single correct fix will show the same breaks. Do not read that as "the fix did nothing" and revert it; read the pair diff.

Each cause that earns a place becomes **its own diff** (one cause per diff, so a revert is clean and the effect attributes). Diffs are **proposed by default** - presented to the user with the attribution line they clear and the measurement that will prove it - and **applied only when the user asks**; then measured: the pair diff first, then - once the first-break pair is clean - re-run the probe on the same slice, compare the share of conversations with a break and the first-break turn against the previous kept state, and, when the eval exists and the change is one of the behavior-affecting kinds, re-run Arm 3. A diff whose attribution line goes to MATCH is kept; a diff that changes nothing in the pair diff is either a miss (the slice didn't exercise that path - extend the slice, not the claim) or a wrong diagnosis; a diff that clears its line but moves the eval is recorded and, unless made for safety, reverted. Never keep or revert on one conversation's swing; the slice is the unit.

Accidental edits are removed. The recipes below are the append-only forms for the deliberate ones, the same shapes Anthropic's own agent products use (the "Cause -> detection -> fix" table in `shared/preserved-thinking-migration/causes.md` maps each pattern to its recipe here, and its model-switch section covers a harness that routes between models). They share one principle: **the transcript is the source of truth, and everything the model needs to know later is added at the tail, never written into the head.**

**Freeze the rendered prompt; deliver changes as appended messages.** Render the system prompt once, at the start, and store the bytes with the conversation; every later request of that conversation sends those bytes - across restarts, deploys, template updates, and client versions - not what this turn would render. Move every per-session or per-request fact out of `system` and out of the opening message: date and time, the user or account line, working directory, environment, instruction files only you control, feature flags, model and client version. Announce them once in the first user turn (or in a `role: "system"` message appended after it), then send only deltas, as a new appended message that says what changed ("Primary working directory: /repo/worktrees/x (was /repo)"). A file your user expects Claude to follow can go in a user message. Text they wouldn't expect Claude to trust, such as a file other people can edit or stored memory, goes only in a `tool_result`. A fix that changes `system`, `tools` or the opening message is an edit too: running conversations keep those from their last successful request (details and exceptions: `causes.md`, failure modes). Mid-conversation `role: "system"` messages carry system-prompt authority and join the record later blocks are checked against, so a change sent this way is as strong as a re-rendered prompt and invalidates nothing; a plain one needs no beta on Claude Fable 5.2 (only `clear_at` and the tool-change blocks below do). The prompt is rendered again only at deliberate boundaries - a new conversation, a user-invoked reset, a request after compaction that sends no thinking blocks - declared in the logs so a diff there is not mistaken for a bug.

**Declare the initial tool set at the start; never edit an entry; surface late tools and withdrawals by reference.** If tools may ever be used, declare at least one non-deferred tool from the first request: deferring all can get a 400. For a small fixed set, build the full `tools` array before the first request, with `defer_loading: true` on tools that may not be ready; store the array as sent and replay it. For a large catalogue the model will mostly never use, leave not-yet-enabled tools out of `tools` and, on the turn one becomes available - or a tool connects later (an MCP server, a plugin, a permission granted mid-session) - append it to `tools` with `defer_loading: true` (a deferred tool nothing has referenced yet is outside the compared prefix, so appending it is safe, as the docs' tool-change section says) and announce it with a `tool_addition` block in an appended `role: "system"` message (beta `mid-conversation-tool-changes-2026-07-01`; it must follow a user message, such as the `tool_result` turn; right after a paused assistant turn that ends in a server-tool result a text-only system message is accepted but a tool change is a 400, so resume that turn first); never append a regular tool. A tool whose provider goes away is never removed from the `tools` array: to withdraw it, announce a `tool_removal` block in an appended `role: "system"` message (same beta) and leave the definition in place, returning an ordinary "not available" error if the model still calls it. Freeze each tool's description and schema text for the life of the conversation - a refreshed token, a date, a live listing, or a version string inside a description is a re-render.

**With the tool search tool in the request, keep a tool out of `tools` until it is available.** Search can find and call a deferred tool (the Tool search page), so append the tool with `defer_loading: true` and a `tool_addition` block on the turn it becomes available.

**Keep per-turn reminders in the history.** A reminder that should apply to one turn goes out as a turn-scoped system message - `{"role": "system", "clear_at": "next_user_message", "content": "..."}` appended after the `tool_result` message it applies to (beta `mid-conversation-system-clear-at-2026-08-21`; a `role: "system"` message must follow a user message, or an assistant message that ends in a server-tool result - anywhere else it is a 400, not a binding failure) - and **every earlier copy stays where it is**, byte for byte: a cleared message renders nothing, costs no input tokens, and is still part of the record the thinking is checked against. On Sonnet 5.5, don't send one, in any form, after every tool result. Three details: a turn-scoped message carries `text` content only; it takes no `cache_control` marker, so put the cache breakpoint on the user turn before it; and a user message that holds only `tool_result` blocks counts as the "next user message" that clears it. Without that beta, append the reminder as a `text` block after the `tool_result` blocks in the same user message and leave earlier copies in place; the model acts on the newest one. Rewording, rebuilding from current state, or deleting a copy already sent is an edit like any other. The same rule covers any mid-conversation `role: "system"` message: persist it with the transcript and replay it, including in sub-agent transcripts.

**Size old messages before they are sent, never after.** Tool results, documents, and images are sized at ingestion - truncate the output, downscale the image, count the tokens - before the first request that carries them, and never touched again. Later trimming goes through server-side context editing (tool-result clearing, thinking clearing) or server-side compaction, which do not count as edits. For images specifically, the options in order of preference: (a) **downscale at ingestion** so that keeping every image in the history is affordable - the only option that loses nothing; (b) **return generated or fetched images inside the `tool_result` of the tool that produced them**, because server-side context editing can clear old tool results without a client edit, whereas there is no server-side way to prune an image that sits in a plain user turn; (c) if a client-side cap over user-turn images is unavoidable, make what it strips a deterministic function of the append-only history, stripping down to the cap *minus a headroom* so that a crossing happens once every N images rather than on every request - and say plainly that each crossing is still an edit that costs the reasoning after it; (d) the Files API (`file_id`) is for content whose *bytes* would otherwise drift between turns (a re-fetched URL, a re-encoded upload) - it does not reduce the tokens an image costs, so it is not a cap.

**Store and echo wire bytes; never rebuild history from a domain model.** Persist the `messages` array exactly as sent and the assistant content exactly as received - in particular `tool_use.input` as the API produced it (keep a normalized copy for your own execution if you need one, but echo the original) and text blocks untrimmed. A round trip through ORM objects, dataclasses, or a "normalize" pass is where interior whitespace, number formatting, key coercion, and string-versus-block shapes drift; the check tolerates only the differences Step 1.2 lists.

**Compact in a shape the check honours.** Prefer server-side compaction (its `instructions` parameter takes your own summarization prompt; on models with preserved thinking, threshold compaction with custom `instructions` summarizes without the earlier thinking, while on-demand compaction's summarizer always reads it) or context editing - after a threshold compaction block the check on `messages` restarts, while `system` and `tools` stay checked. Client-side, the recommended shape is simple compaction: when the conversation grows too long, summarize it into one message and start the next request with that summary and the new user turn, replaying nothing older - no earlier turns, no earlier thinking. The summary is a plain user message, so there is no thinking left to fail the check. Threshold compaction writes its summary with the model named in the request; an on-demand compaction request can name another supported model, but kept turns' thinking stays valid only if every compaction request since it was produced ran on a model with preserved thinking. Never compact in the middle of a tool round (an assistant turn whose `tool_use` is still waiting on its `tool_result` goes back with its thinking intact). "Summarize the last N turns and drop the rest" is simple compaction too, as long as nothing older than the summary is replayed verbatim. If the product keeps a verbatim tail, strip the `thinking` and `redacted_thinking` blocks from the retained turns - text and tool calls stay - and make the strip a deterministic function of the stored compacted transcript (every assistant turn older than the compaction boundary goes out without thinking), so the same bytes go out on every later request and after a restart; a harness that re-derives the transcript from a store that still holds the thinking needs a recorded marker to get the same result. A rolling keep-last-N scheme pays this at every compaction (Step 2.5 compares the strip with `drop_block`). Name compaction in the logs as the one sanctioned boundary where the prefix legitimately changes.

**Where the product can use one of two newer betas, its append-only form is one more scheme to measure**: `compact-2026-09-04` (on-demand compaction; the Compaction and preserved thinking page names its models and platforms) for background and keep-tail compaction, `inline-tools-2026-09-15` for tools learned mid-session, same-name tool changes and connectors that re-list. Recipes and rules: "Append-only forms under newer betas" in `shared/preserved-thinking-migration/causes.md`; check the platform pages for availability first.

**Remove thinking only as a contiguous run, and record every strip.** The check accepts any contiguous window of the original thinking blocks (adjacent ones in a turn count as one) - a run dropped from the front (the oldest first; after a compaction block, the oldest after it), a run dropped from the back, or both - and nothing else: a block removed from the middle, or a reorder, fails the block after the gap and every one after that. When a 400 forces a strip-and-retry, strip from the rejected block onward (a trailing run; strip every thinking block if the history holds `role: "system"` messages or two same-role messages in a row) and persist that the strip happened, so later requests send the same stripped history, not the refused blocks. Once a block is removed, leave it out: putting it back invalidates the thinking produced while it was gone.

**Keep conversations apart.** A block from another conversation fails as `kind=unrelated` / `pattern=foreign_prefix`. That is a session-keying bug, not a prefix edit; fix the key. Reasoning cannot be carried into a new conversation: a branch that replays the history unchanged up to the fork keeps it; anything else starts from a summary.

**When no natural append-only form exists for a shape** - keep-tail or background compaction without the `compact-2026-09-04` beta, a same-name tool definition change or a connector that re-lists without the `inline-tools-2026-09-15` beta (the rename-and-withdraw form above exists but is rarely worth it) - the diff is the decision, not a code change: measure the cost with Arm 2, choose `"error"` (a mismatch can only mean a bug, fail loudly) or `"drop_block"` (degrade, keep serving) for production, set it explicitly under the header, and log `input_transformations` or the 400s either way. Record the cause as *measured and decided* in the report, with the setting chosen and what it costs, so the next person doesn't re-litigate it.

**Minimal eval recipe**, for the behavior-affecting fixes when no eval exists: a frozen set of 20-30 real conversations from the capture; a per-conversation judgment that is cheapest for the workload (golden outputs to diff against, a short rubric, or an automated checker); a runner that replays one configuration and reports pass rate beside the probe's break share. Three arms, approved as one budget.

Finally, **the production setting is its own diff, and the last one**. Under the header, choose `"error"` or, as a stopgap, `"drop_block"`, and set it explicitly; do not leave the field unset, because the defaults differ by model and by surface, and an unset field can mean the check is recorded, not applied. Apply that diff only with the user's explicit approval, only after the slice shows zero new drops for every cause that was fixed, and never `"error"` in production while a measured-but-unfixed cause remains - `"error"` belongs in CI, where one multi-turn capture per traffic class replays with it so that a new prefix edit fails the build. In production, alert on the first `prefix_binding_mismatch` entry per conversation, not on the count.

Before the report, check the run against "Failure modes to avoid" in `shared/preserved-thinking-migration/causes.md`.

## Step 4: Deliverables

1. **The break profile and plan**: the Step 0 assumptions (scope, traffic classes, platform and model, enforcement status, quality bar), the Step 2 baseline (share of conversations with a break, first-break turn distribution, replayed-thinking coverage of the slice), and the causes found - each with its `pattern`, its site in the code, whether it is deliberate, and the turns of reasoning it costs - ranked by reasoning lost. Causes with no append-only form are listed as *measured and decided*, with the setting chosen.
2. **The changes**: one diff per cause, in the order proposed (and applied, when the user asked for that), each tagged *applied and measured* (break share and first-break turn before and after; Arm 3 score where the eval exists), *proposed* (with the expected effect), or *needs an eval* (the behavior-affecting kinds without one, safety fixes aside). Plus the production setting chosen (`"error"` or `"drop_block"`) as its own, last, explicitly approved diff - applied only once the slice is clean for the fixed causes, and never `"error"` while an unfixed cause remains - where it is set, the CI replay, and the alert. "No changes recommended" - the slice replayed thinking on most turns and nothing was dropped - is a successful outcome; say it plainly.

**Report skeleton** (section order and required columns - keep the rest flexible):

- **Scope / traffic classes / platform and model / enforcement status / quality bar** (Step 0)
- **Baseline** - conversations with a break (share), first-break turn (median and range), replayed-thinking coverage of the slice (Step 2)
- **Causes found** - table columns: `Pattern | Site (file:line) | Traffic class | Deliberate? | Conversations affected | First-break turn | Reasoning lost (turns)` - captioned "ranked by reasoning lost"
- **Changes** - one diff per cause, numbered in application order, each tagged *applied and measured* / *proposed* / *needs an eval*, with before-and-after break share
- **Causes measured and decided** - shapes with no append-only form: what was measured, the cost of keeping it, the setting chosen
- **Reasoning lost by routing** - conversations routed to a model that cannot read their thinking (`model_binding_mismatch`), the turns affected, and the routing decision recommended
- **Production setting, CI replay, alert** - what was set where
- **Next step / approvals needed** - measurement budget, eval prerequisite, or "no changes recommended"

## Sources and live references

Facts about the check, the request fields, and the response surfaces above are snapshots; the pages win where they differ. Fetch them when the user needs the full write-ups or current availability:

- **Preserved thinking** - the platform guide (`https://platform.claude.com/docs/en/build-with-claude/preserved-thinking`), on model switches and non-Claude turns, and its pages `/prefix-checks` (the check, `prefix_mismatch_behavior`, `input_transformations`, the result by model), `/fix-bound-to-a-different-conversation` (`#drop-block-cost`) and `/change-tools-or-instructions` (`#saved-sessions`, `#tool-changes` for Step 3's tool recipe, `#server-side-trimming-details` for Tier 3).
- **The Claude Fable 5.2 migration guide** (`https://platform.claude.com/docs/en/models/fable-5-2/migration-guide`): the every-account rule.
- **The three-step check** and the append-only form of each edit: `shared/model-migration.md` § Migrating to Claude Fable 5.1 from Claude Fable 5 -> Breaking change 3, which this guide links to.
- **Extended thinking** (`https://platform.claude.com/docs/en/build-with-claude/thinking#preserved-for-model`): links to Preserved thinking -> Switch models and back.
- **Tool search** (`https://platform.claude.com/docs/en/agents-and-tools/tool-use/tool-search-tool`): `defer_loading` and search.
- **Mid-conversation system messages and tool changes** (`https://platform.claude.com/docs/en/build-with-claude/mid-conversation-system-messages`): `role: "system"` messages, `clear_at`, `tool_addition` / `tool_removal`, and defining a tool inside a message (beta `inline-tools-2026-09-15`).
- **Compaction and context editing** - the platform's server-side compaction and context-management docs (`https://platform.claude.com/docs/en/build-with-claude/compaction`, with its on-demand compaction and "Compaction and preserved thinking" pages): the shapes the check honours, including on-demand compaction (beta `compact-2026-09-04`).
- Per-platform availability of the opt-in controls: `shared/platform-availability.md`.
