# Preserved Thinking - Causes, Fixes, and the Keep List

> **Reference for `shared/preserved-thinking-migration.md`** (the `preserved-thinking-migration` workflow). This file is not a workflow: it holds four lookups that the guide uses - the rules for a conversation that switches models, the "Cause -> detection -> fix" table, the keep list, and the failure modes to avoid - kept apart from the guide so that the guide fits in one Read. Read this file when the guide sends you here (Step 1.4, Step 2, or Step 3), and use the step numbers below as references into that guide.

## Switching models mid-conversation

A harness that routes one conversation to more than one model - a cheaper model for easy turns, a fallback when the primary is unavailable, an upgrade from the model the conversation started on - meets a second check that shares the response with the prefix check. The rules below are what the API does today, as observed on the Claude API with `claude-opus-5`, `claude-opus-5-5`, `claude-fable-5`, and `claude-fable-5-1` in both `prefix_mismatch_behavior` modes; the Preserved thinking page (under "Sources and live references" in `shared/preserved-thinking-migration.md`) states the same rules, and its "Which model switches keep the reasoning on the Claude API" section lists which models read which blocks.

**Is the model part of what the signature records?** Yes. A `thinking` block's `signature` records the model that produced it alongside the conversation record and the previous thinking block. When the block is replayed, the API first asks whether the model now reading it reads blocks from the model that produced it (the page's rule: that model, or one of a fixed set of other models) - the *model check* - and only then whether the conversation before the block is unchanged - the *prefix check*. The `model` field of the request is not part of the conversation record, so changing it is not an edit: **a model switch by itself never fails the prefix check.** Per the Preserved thinking page, **model switches work the same way on every platform**: where this skill says that one model reads another's blocks on named platforms, that platform list is out of date, and the model reads them on every platform that offers both, Amazon Bedrock and Microsoft Foundry included. The account rules below still apply.

**Does a switch break the check?** As of 2026-09-03 the API behaves as follows: a model switch does not fail a request - upgrade, downgrade, a round trip, and a downgrade combined with an edit all return 200, in `"error"` mode and in `"drop_block"` mode. `"error"` makes *edits* loud; it does not make a *model switch* loud, because the model check has no error setting: a block the current model cannot read is dropped, not rejected. Read the Preserved thinking page for the current rule. What differs by direction is whether the earlier reasoning is used:

- **Upgrade (an older model's blocks replayed to Claude Fable 5.1): nothing to do.** Claude Fable 5.1 reads thinking produced by Claude Opus 5 and Claude Fable 5, among other earlier models (the Preserved thinking page's "Which model switches keep the reasoning on the Claude API" section has the full list). The blocks are kept, fed to the model, counted in input tokens, and `input_transformations` is `[]`. An older model's block carries no conversation record for Claude Fable 5.1 to compare, so an edit made before such a block does not invalidate it; a conversation migrated from Claude Opus 5 can only break on the turns Claude Fable 5.1 produces from then on.
- **Downgrade (Claude Fable 5.1's blocks replayed to Claude Opus 5 or Claude Fable 5): the reasoning is lost for that request, not the request.** The older model cannot read them, so the API leaves them out of that call, reports each one as `{"type": "thinking_dropped", "reason": "model_binding_mismatch", "path": ...}` when the beta header is on, and does not bill the dropped tokens. As of 2026-09-03 this is not a 400 in either mode, and there is no diagnosis header (that header belongs to the prefix check). Your `messages` array is never edited: the blocks stay in your history.
- **Round trip (Claude Fable 5.1, then an older model, then Claude Fable 5.1 again): nothing is lost, provided the client keeps the history intact.** Back on Claude Fable 5.1 every block is read again - the ones from before the switch, the older model's own thinking block, and the ones minted after the return. Observed through four turns: a Claude Fable 5.1 block minted after the older model's turn is valid, and the chain of Claude Fable 5.1 blocks does not care that a turn between them came from another model. The same four-turn history sent back to the older model drops exactly the Claude Fable 5.1 blocks and keeps its own.
- **Claude Opus 5.5 runs the same prefix check, and sits beside Claude Fable 5.1, not under it.** Everything in this file that names Claude Fable 5.1 as the model that runs the prefix check holds for Claude Opus 5.5 too (observed 2026-09-23: an edited history is a 400 in `"error"` mode, a `prefix_binding_mismatch` drop in `"drop_block"` mode, and a `thinking_mismatch_allowed` entry with the field unset). What differs is who reads whose blocks, per the Preserved thinking and Thinking pages: Claude Opus 5.5 reads thinking from Claude Opus 5, from earlier Opus, Sonnet and Haiku models, and, on the Claude API and Google Cloud Vertex AI, from Claude Sonnet 5.5 and Claude Haiku 5.5, but not from Claude Fable or Claude Mythos models; on the Claude API, Claude Fable 5.1 and Claude Mythos 5.1 read Claude Opus 5.5's blocks; Claude Fable 5.2 and Claude Mythos 5.2 read them too (platforms: `shared/model-migration.md` -> Migrating to Claude Fable 5.2 -> Breaking change 2), as do Claude Opus 5.6 and Claude Sonnet 5.6 (below), and no other model does. So Claude Opus 5 to Claude Opus 5.5, Claude Sonnet 5.5 or Claude Haiku 5.5 up to Claude Opus 5.5 on the Claude API and Google Cloud Vertex AI, and Claude Opus 5.5 up to Claude Fable 5.1 on the Claude API, keep the reasoning (`[]`), and per those pages so does a move up to Claude Fable 5.2 or Claude Mythos 5.2 on the platforms in `shared/model-migration.md` -> Migrating to Claude Fable 5.2 -> Breaking change 2 (observed 2026-11-25 on the Claude API for Claude Fable 5.2: `[]`); Claude Fable 5.1 to Claude Opus 5.5, or Claude Opus 5.5 to a model that doesn't read its blocks, is a downgrade in the sense above - `model_binding_mismatch` drops, 200 in both modes.
- **Claude Sonnet 5.5 runs the same prefix check too, and reads a different set of blocks.** Observed 2026-09-29: an edited history is a 400 in `"error"` mode, a `prefix_binding_mismatch` drop in `"drop_block"` mode, and a `thinking_mismatch_allowed` entry with the field unset. Per the Preserved thinking and Thinking pages, Claude Sonnet 5.5 reads thinking from Claude Sonnet 5, Claude Opus 4.8, Claude Haiku 4.5 and earlier models, and, on the Claude API and Google Cloud Vertex AI, from Claude Haiku 5.5, but not from Claude Opus 5, Claude Opus 5.5, or any Claude Fable or Claude Mythos model; on the Claude API and Google Cloud Vertex AI, Claude Opus 5.5 reads Claude Sonnet 5.5's blocks. Claude Fable 5.2 and Claude Mythos 5.2 read them too (platforms: `shared/model-migration.md` -> Migrating to Claude Fable 5.2 -> Breaking change 2), as do Claude Opus 5.6 and Claude Sonnet 5.6 (below), and no other model does. So Claude Sonnet 5 to Claude Sonnet 5.5, Claude Sonnet 5.5 up to Claude Opus 5.5 on those platforms, and Claude Sonnet 5.5 up to Claude Fable 5.2 or Claude Mythos 5.2 on the platforms named there, keep the reasoning (observed 2026-10-14 on the Claude API for Claude Opus 5.5: `[]`); a move onto Claude Sonnet 5.5 from an Opus 5-series, Fable or Mythos model, or a move from Claude Sonnet 5.5 to a model that doesn't read its blocks (a server-side fallback to Claude Sonnet 5, for example), is a downgrade in the sense above - `model_binding_mismatch` drops, 200 in both modes. Two things are specific to it. Its thinking type `"between_tools"` (it takes the place of `"disabled"`) does not accept `block_binding` - sending both is a 400 - so in that mode there is no `drop_block`: keep the history append-only, or strip the thinking blocks from the edited turn on; on a request that gets no error, the beta header alone still lists the blocks that failed as `thinking_mismatch_allowed`. And its blocks stay with the account that produced them, or one linked to it: another account sending one gets the block dropped before the model sees it and the request succeeds, reported on the Claude API and Google Cloud Vertex AI, with the beta header, as `{"type": "thinking_dropped", "reason": "organization_binding_mismatch", "path": ...}` (silent without the header); blocks from earlier models are not affected. That is routing between accounts, not a history edit, and `prefix_mismatch_behavior` has no effect on it.
- **Claude Haiku 5.5 runs the same prefix check as well.** Observed 2026-10-14: an edited history is a 400 in `"error"` mode, a `prefix_binding_mismatch` drop in `"drop_block"` mode, and a `thinking_mismatch_allowed` entry with the field unset. Claude Haiku 4.5 doesn't run this check, so a harness that was fine there can fail here. Per the Preserved thinking and Thinking pages, Claude Haiku 5.5 reads thinking from Claude Sonnet 5, Claude Opus 4.8, Claude Haiku 4.5 and earlier models, but not from Claude Opus 5, Claude Opus 5.5, Claude Sonnet 5.5, or any Claude Fable or Claude Mythos model; on the Claude API and Google Cloud Vertex AI, Claude Opus 5.5 and Claude Sonnet 5.5 read Claude Haiku 5.5's blocks. Claude Fable 5.2 and Claude Mythos 5.2 read them too (platforms: `shared/model-migration.md` -> Migrating to Claude Fable 5.2 -> Breaking change 2), as do Claude Opus 5.6 and Claude Sonnet 5.6 (below), and no other model does. So Claude Haiku 4.5 to Claude Haiku 5.5, Claude Haiku 5.5 up to Claude Opus 5.5 or Claude Sonnet 5.5 on those platforms, and Claude Haiku 5.5 up to Claude Fable 5.2 or Claude Mythos 5.2 on the platforms named there, keep the reasoning; a move onto Claude Haiku 5.5 from an Opus 5-series model, Claude Sonnet 5.5, or a Fable or Mythos model, or a move from Claude Haiku 5.5 to a model that doesn't read its blocks, is a downgrade in the sense above - `model_binding_mismatch` drops, 200 in both modes. Two things carry over from Claude Sonnet 5.5. `block_binding` works only with `thinking: {"type": "adaptive"}`: with `{"type": "disabled"}` (which Claude Haiku 5.5 accepts at effort `high` or below) sending both is a 400, so in that mode there is no `drop_block`, and the check still covers the thinking blocks already in the history (observed: an edited history sent with thinking disabled and the beta header alone lists `thinking_mismatch_allowed`) - keep the history append-only, or strip the thinking blocks from the edited turn on. And its blocks stay with the account that produced them, or one linked to it, dropped and reported the same way (`organization_binding_mismatch`).
- **Claude Fable 5.2 and Claude Mythos 5.2 are checked on every account.** Observed 2026-11-25 on the Claude API with Claude Fable 5.2: an edited history is a 400 in `"error"` mode and with the field unset (with or without the beta header), and a `prefix_binding_mismatch` drop in `"drop_block"` mode; Claude Fable 5.1, Opus 5.5, Sonnet 5.5, Haiku 5.5 and Opus 5 drop its blocks (`model_binding_mismatch`, 200), and it reads theirs (`[]`). Per the Prefix checks page: the prefix check is enforced for **every** account on both models (on Claude Fable 5.1 a 400 is possible but not certain), so an edited history is a 400 unless the request sets `"drop_block"`, and the record-only mode (`thinking_mismatch_allowed` with the field unset) is not available. On the platforms in `shared/model-migration.md` -> Migrating to Claude Fable 5.2 -> Breaking change 2 they read each other's blocks and those from Claude Opus 5.5, Claude Sonnet 5.5, Claude Haiku 5.5, Claude Fable 5.1, Claude Mythos 5.1, Claude Opus 5, Claude Fable 5, Claude Mythos 5 and earlier Opus, Sonnet and Haiku models; **no model released earlier reads theirs**. So every move from those models onto Claude Fable 5.2 or Claude Mythos 5.2 there is an upgrade in the sense above, and every move from them to an earlier model - to Claude Fable 5.1, to Claude Opus 5.5, to a refusal-fallback model - is a downgrade (`model_binding_mismatch` drops, 200 in both modes). Everything in this file that names Claude Fable 5.1 as the model that runs the prefix check holds for them, with one difference: with the field unset, a failed check is a 400 on every account, so there is no record-only mode. Their blocks also work only in the account that produced them, or one linked to it (`organization_binding_mismatch` on the Claude API and, where offered, Google Cloud Vertex AI).
- **Claude Opus 5.6 and Claude Sonnet 5.6 are checked on every account too,** and their blocks work only in the account that produced them, or one linked to it. Not yet observed directly. Both read thinking from Claude Opus 5.5, Claude Sonnet 5.5, Claude Haiku 5.5, Claude Opus 5 and earlier Opus, Sonnet and Haiku models, and Claude Opus 5.6 also reads Claude Sonnet 5.6's, Claude Fable 5.2's and Claude Mythos 5.2's. No other model reads their blocks, so every other move away from either is a downgrade in the sense above.
- **Another account's block can also be left out because of that account's standing.** Per the Preserved thinking page, the API can also leave out a thinking block that another account produced, if that account is no longer in good standing. This applies to requests to Claude Fable and Claude Mythos models, Claude Opus 5, Claude Opus 5.6, Claude Opus 5.5, Claude Sonnet 5.6, Claude Sonnet 5.5, and Claude Haiku 5.5. The request still succeeds, and the model answers without that block's reasoning. Like the account rule above, this is about where a block came from, not a history edit, so no fix in this workflow applies to it.
- **A model that reads another model's block runs the prefix check on it too.** Observed 2026-10-14: a Claude Sonnet 5.5 or Claude Haiku 5.5 block replayed to Claude Opus 5.5 is `[]` on an unchanged history and a `prefix_binding_mismatch` drop after an edit to the first user message. Moving a conversation up does not clear an edit made before the switch.
- **A downgrade can hide an edit for one request.** The model check runs first, so a block the older model cannot read is never prefix-judged: a request that switches down *and* edits earlier content reports only `model_binding_mismatch`, even in `"error"` mode. The edit is still there; it surfaces on the next Claude Fable 5.1 turn as an ordinary prefix break (a 400 in `"error"` mode, `prefix_binding_mismatch` in `"drop_block"` mode). Scan and measure every turn of a mixed-model conversation, not only the turn where the switch happened.
- **Turns from a non-Claude model** do not invalidate earlier thinking, provided they are appended after the existing history as ordinary assistant messages (`text` and `tool_use` content, no `thinking` blocks) and nothing earlier changes. Claude Fable 5.1 thinking minted after such a turn stays valid.

**Does changing a tool description break the check?** Yes. Tools are compared as their full definitions - name, description, and `input_schema` - so changing even one tool's description invalidates every thinking block minted before the change, reported as `prefix_binding_mismatch` with `pattern=tool_schema_changed` (the API reports a description edit and a schema edit with the same word). Adding or removing a plain tool has the same effect, reported as `tool_set_changed`. Reordering tools is fine, and a `defer_loading: true` tool is outside the comparison until something references it. The fix is the `tool_schema_changed` and `tool_set_changed` rows: freeze each tool's text for the life of the conversation, and add or withdraw tools by reference - or, under `inline-tools-2026-09-15`, append a `tool_addition` carrying the new definition ("Append-only forms under newer betas", below).

**Cause -> detection -> fix.** A model switch produces findings in two shapes, and only the second is a harness bug:

1. **The conversation is routed to a model that cannot read its thinking.** *Detection*: `model_binding_mismatch` entries on the older model's turns; the probe prints them as `model_drops=N` per turn and `model_drop_turns` per conversation, apart from the prefix-break count, and `prefix_diff.py` prints `model_switch=A->B` on the pair where the `model` field changed (never as a MISMATCH). *Fix*: a routing decision, not a history edit. Send the same `messages` - thinking blocks included - to every model (2(c) below has the one exception), and leave the beta header and `block_binding` field in place across the switch (the object is accepted wherever the request's `thinking` type allows it, which on every model that runs the check means `adaptive`). If the product needs the reasoning on those turns, keep the conversation on the model that produced it and switch models at conversation boundaries; if it needs the older model on those turns, accept that they run without the newer reasoning. Report it as *reasoning lost by routing* - conversations and turns affected - beside the prefix breaks, so the owner can decide.
2. **The switch triggers an edit.** Three kinds, each an ordinary prefix break with the switch as its trigger: (a) the harness strips thinking blocks on a switch, or rebuilds the history from what each model was shown - the diff shows the blocks removed (`predecessor_missing` if from the middle), and the reasoning is gone for good when the conversation returns; *fix*: stop stripping, the API already leaves out what the current model cannot read. (b) A re-rendered system prompt or tool list that *persists* past the switch - a fallback banner that stays in `system` from then on, a prompt that depends on which model answered last - reaches Claude Fable 5.1 together with blocks minted under the old text: `system_rerendered`, `tool_set_changed`, or `tool_schema_changed` on the first Claude Fable 5.1 turn after it (on a downgrade the older model's turn in between reports only the model drop). Giving each model its own fixed prompt or tool set is the same break whenever one model that runs the prefix check reads blocks from another that runs it. Observed 2026-12-16 on the Claude API, in `"error"` mode: Claude Sonnet 5.5 to Claude Opus 5.5 is a 400 on the switch, and Opus 5.5 to Sonnet 5.5 and back is a 400 on the return, both on Sonnet 5.5's block (`"drop_block"` drops only the other model's blocks). It passes when the other model's blocks carry no conversation record (observed with Claude Opus 5), and blocks a model cannot read are never prefix-checked. `prefix_diff.py` passes a round trip through a model that doesn't run the check (by its Claude API ID) when the return undoes a change to `system` or `tools`. Otherwise it doesn't know which models read each other's blocks: it flags the first switch, and a return that replays new blocks from the other model, even where the API accepts them, so confirm with the probe. *Fix*: send the same `system` and `tools` to any two models where one checks the other's blocks; any other model can keep its own, unchanged across its turns. Deliver per-model instructions (saying that they replace the last model's), and anything that must change mid-conversation, as an appended `role: "system"` message. If the route switches inside a tool loop, where Claude Sonnet 5.5 can ignore such messages, put each model's instructions, labeled, in the shared `system` instead. (c) A request shape the target model does not accept - a `thinking` configuration it rejects (a 400 from request validation whose text names the field, not a binding failure), or mid-conversation `role: "system"` messages, and with them `tool_addition`, `tool_removal` and `clear_at`, on a model the Mid-conversation system messages page does not list (Claude Sonnet 5, for example); *fix*: the same `messages`, with a `thinking` setting and message shapes that each model in the route accepts. The exception is a model that doesn't accept `role: "system"` messages: leave them out of its requests only (instructions and tools still in force go in its top-level `system` and `tools`), keep them in the stored history, and send the full history again on a model that accepts them. The pair diff can flag those switch pairs; when these messages are the only difference, that is not a finding.

## Cause -> detection -> fix

The `pattern` column is the word the API's diagnosis header and the diff script both use. "Diff shows" is the attribution line from `prefix_diff.py`; "scan lead" is the heuristic `--scan` reports; the fix is the append-only form from Step 3 of `shared/preserved-thinking-migration.md`. One caution on reading the pattern word: for a summary-plus-tail compaction the header's word depends on how much was removed - the same code path reports `tail_kept`, `compaction_summary`, or `unknown` with `kind=blocks_replaced` on different conversations - so identify that cause by the kind (`blocks_removed` or `blocks_replaced`) together with the diff's attribution lines, not by one pattern word.

| Tier | `pattern` (and `kind`) | What the harness did | Diff shows | Scan lead | Fix |
|---|---|---|---|---|---|
| 1 | `system_rerendered` (`system_changed`) | The system prompt was rebuilt with per-request content: time, cwd, account line, memory or instruction files, flags, version strings | `system[i] changed at char N` | time and environment reads near prompt builders; templates rendered per request | Render once, store the bytes with the conversation, replay; per-session facts go into the first turn; changes go out as appended `role: "system"` messages. A file goes in a system message only if you alone control it; one your user expects Claude to follow can go in a user message; a file or stored memory they wouldn't expect Claude to trust goes only in a `tool_result` |
| 2 | `tool_set_changed` (`tools_changed`) | A tool was added or removed after the first request: a plugin or MCP server connected late, a provider disconnected, a permission changed | `tools: X added` / `removed` | `tools` mutated after session start; a tool listing fetched per request | Declare the full set at start; append a late tool with `defer_loading: true` (safe while unreferenced) and announce it with `tool_addition` in an appended system message - never append a regular tool; never remove one from the array - withdraw it with a `tool_removal` block and leave the definition in place, returning an ordinary "not available" error if the model still calls it |
| 2 | `tool_schema_changed` (`tools_changed`) | Same tool names, different description or schema text: a date, a refreshed token, a live listing, a version inside a description | `tools: X description changed at char N` | descriptions or schemas built from templates or state | Freeze each tool's text for the conversation; store and replay the definitions as sent. Without the `inline-tools-2026-09-15` beta no append-only form expresses a same-name change - a new name is the only way to offer changed text; under it, append a `tool_addition` carrying the new definition instead (the betas section below) |
| 1-2 | `system_and_tools_changed` (`multiple`) | Both re-rendered, messages untouched: a connector landing on request 2, or a restart or resume re-deriving both | both of the above | startup, resume, reconnect paths | Replay the stored prompt and tool text across restarts, and across model switches (a switch is not a boundary: a re-render that persists into later requests on the model that minted the blocks is this break, with the switch as its trigger; a fixed prompt per model can be too: 2(b) above); the only declared boundaries are a new conversation, a user-invoked reset, and a request after compaction that sends no thinking blocks |
| 1 | `first_message_rewritten` (`blocks_modified` / `blocks_removed`, often with `system` in `sections`) | The opening user message carried context rebuilt from live state: environment, instructions, a session date | `messages[0] (user) content[j] changed at char N` | `messages[0]` assigned after creation; a context header rendered per request | Announce context once and freeze it; send later changes as an appended message describing the delta (a file or stored memory your user wouldn't expect Claude to trust goes only in a `tool_result` block, the first version included). Moving text out of a running conversation's opening message is this same break: see "Moving a file out of a running conversation" below |
| 3 | `rolling_truncation` (`blocks_removed`) | The oldest turns were dropped whole - a sliding window | `messages[0..k] removed` | `messages[-N:]`, keep-last, window size | Without the `compact-2026-09-04` beta no client-side form keeps the thinking (with it, on-demand compaction does, but the window must summarize rather than only drop - the betas section below). The choices: server-side compaction or context editing; simple compaction (summary plus new turn, nothing older); or keep the window and strip the retained turns' thinking as a deterministic, recorded strip, or send `drop_block` (equivalent in effect) - measured |
| 3 | `tail_kept` (`blocks_removed`) | A run of older turns removed (or replaced by a summary the record can't see) with the first message kept and the newest turns verbatim - keep-tail compaction or keep-first truncation | `messages[i..j] removed`, `messages[0]` intact | `summarize(messages[:-k])` plus `messages[-k:]` | Same as above; the retained turns' thinking cannot verify without the `compact-2026-09-04` beta (it does behind an on-demand compaction block, the betas section below) - send `drop_block` from the compaction onward or strip that thinking as a recorded decision, never mid tool-round; measure, decide, and record the decision |
| 3 | `compaction_summary` (`blocks_replaced`) | Older turns replaced in place by a shorter summary, the tail intact | `messages[i..j] replaced by 1 message(s)` | same | Same; or move the summary to simple compaction (replay nothing older than the summary); or, under `compact-2026-09-04`, on-demand compaction (the betas section below) |
| 4 | `tool_results_rewritten` (`blocks_modified`) | Old `tool_result` content trimmed or cleared after it was sent | `messages[i] (user) content[j] (tool_result) changed at char N` | tool-result truncation applied to earlier turns | Bound outputs before the first send; later clearing through server-side context editing (`clear_tool_uses_20250919`, beta `context-management-2025-06-27`); a client-side prune only at a declared boundary, as a pure function of the growing history |
| 1 | `tool_use_rewritten` (`blocks_modified`) | Old `tool_use.input` re-encoded or normalized on replay | `content[j] (tool_use) changed` | input normalizers, `to_dict` on tool calls | Echo `tool_use.input` exactly as received; normalize a copy for execution only |
| 1 | `reserialized` (`blocks_modified`) | Many blocks differ slightly across types: a lossy round trip through the app's own message model (interior whitespace, number formatting, coerced keys, trimmed text) | many `changed at char N` lines across messages | `from_dict`/`to_dict`, JSON re-encoding of history, `.strip()` on content | Persist and replay the wire JSON; never rebuild messages from domain objects |
| 2 | `reminder_stripped` / `history_block_stripped` / `block_inserted` (`blocks_removed` / `blocks_inserted`) | A per-turn text block injected into a user turn and removed on the next request (or added after the fact) | `messages[i] (user) content[j] (text) removed` / `inserted` | regex strips of reminder tags; inject-then-strip helpers | Turn-scoped system message (`clear_at: "next_user_message"`) appended after the tool results, every earlier copy left in place; without the beta, a text block after the `tool_result` blocks, left in place. On Claude Sonnet 5.5, don't send either form after every tool result |
| 2 | `system_block_rerendered` / `system_blocks_stripped` | A mid-conversation `role: "system"` message re-rendered in place, or several dropped (a sub-agent transcript replayed without them) | `messages[i] (system) changed` / `removed` | transcript stores that don't keep system messages | Persist them with the transcript and replay verbatim |
| 3 | `media_stripped` (`blocks_removed` / `blocks_modified`) | Images or documents in earlier turns dropped, downsized, or replaced by a placeholder - a client media cap | `content[j] (image) removed` | image caps, resizing of stored turns | Downscale at ingestion; return images inside the producing tool's `tool_result` so server-side context editing can clear them; if a user-turn cap is unavoidable, strip deterministically to cap-minus-headroom and accept that each crossing is an edit; `file_id` only for bytes that would drift |
| 1 | `image_url_resigned` (pattern) / `media_content_changed` (kind) | A URL-sourced image or document whose block changed, or whose bytes differ from the first fetch | `content[j] (image) changed` | URL re-signing, re-uploads | The check compares the bytes, not the URL string: a rotated URL to the same bytes is fine; for content referenced across turns use a `file_id` or base64 from the first request, because switching an earlier block from a `url` source is itself an edit |
| 4 | `predecessor_missing` / `predecessor_reordered` (kinds of the chain check; the header reads `kind=predecessor_missing; pattern=not_applicable`) | A thinking block removed from the middle, or re-ordered, with the rest of the prefix intact | `! messages[i] re-sent with a different set of thinking blocks` | filters on `type == "thinking"`; serializers that drop unknown block types or skip empty `thinking` blocks (one that keeps the block but drops its empty `thinking` field gets a 400 instead); a hand-rolled stream parser that loses the `signature_delta`; strip-and-retry without a record | Keep the replayed thinking blocks a contiguous window of the original (drop from the front or the back, never the middle); make any forced strip deterministic and recorded so it replays identically |
| 3 | `unknown` with kind `blocks_removed` or `blocks_replaced` | A shortening of the history that the API does not name more specifically, or several edits at once | `messages[i..j] removed` / `replaced by 1 message(s)` | the same leads as the truncation and compaction rows | Read the attribution lines; the fix is the truncation or compaction one above |
| - | `foreign_prefix` (`unrelated`) | A block from another conversation replayed (on a long conversation; a short one reports an ordinary `multiple` / `system_and_tools_changed`) | no pair diff (it is a different conversation) | session keys, multiplexed stores | Fix the session keying |
| - | (no pattern) | A drop or 400 on a pair where nothing you sent differs - the diff shows no change and the digests match | no diff | - | Not a harness bug; report the request id to Anthropic |
| 4 | `thinking_modified` (a separate 400, "cannot be modified") | A replayed thinking block's text differs from what the API returned - truncated, summarized, re-wrapped | `! the thinking text of the block in messages[i] differs` | stores that trim or reformat thinking text | Store and replay thinking blocks byte for byte |
| 0 | `model_binding_mismatch` (model check; no `pattern`, no header) | The conversation was routed to a model that cannot read its earlier thinking - a downgrade, a cheaper-model route, a fallback | `model_switch=A->B` on the pair, verdict unchanged; the probe's `model_drops` | model ids chosen per turn; fallback or router code | Not a history edit: send the same `messages` to every model (without `role: "system"` messages for a model that rejects them), keep the field and header in place, and decide the routing - pin the conversation to the producing model, or accept that the older model's turns run without the newer reasoning; report it as reasoning lost by routing |
| 1-2 | `system_rerendered` / `tool_set_changed` / `tool_schema_changed` / `predecessor_missing`, triggered by a switch | A re-rendered prompt or tool list that persists past the switch (a fallback banner, a prompt keyed to the last responder), or thinking stripped on the switch; on a downgrade the edit is reported only on the next Claude Fable 5.1 turn. A fixed prompt or tool set per model is this break too when one model prefix-checks another's blocks (2(b) above) | the row for that pattern, on the pair after the switch (with per-model prompts the diff can flag a pair the API accepts and pass one it rejects - confirm with the probe) | prompts or tool lists that change with the route; thinking filtered on a switch | The row for that pattern: the same `system` and `tools` where one model checks another's blocks, per-model instructions and changes as in 2(b) above, and never strip thinking on a switch |

With the MCP connector, a tool list that changes between requests is an edit for Claude Fable 5.2 thinking blocks, but not for Claude Fable 5.1 or Claude Opus 5.5 blocks. On any model with preserved thinking, test the integration, or pin the list where that's supported (`https://platform.claude.com/docs/en/agents-and-tools/mcp-connector.md`, Pin an MCP server's tool list).

## Append-only forms under newer betas

Two newer betas add an append-only form for shapes the table above marks as having none without them. On-demand compaction (`compact-2026-09-04`) has this form, where thinking in the kept turns stays valid, on the Claude API, Claude Platform on AWS, Google Cloud Vertex AI, Microsoft Foundry and Claude in Amazon Bedrock (`bedrock-mantle`). The models differ by platform: treat it as not available for a model the docs don't list on that platform, such as Claude Fable 5.2, Claude Mythos 5.2 and Claude Mythos 5.1 on Amazon Bedrock. The Availability section of `https://platform.claude.com/docs/en/build-with-claude/compaction-thinking-blocks` names the form's models and platforms. The Models API's `capabilities.compaction`, read with the beta header, reports on-demand compaction itself, not this form. Defining a tool inside a message (`inline-tools-2026-09-15`) is documented for the Claude API, Claude Platform on AWS, Claude Models on Google Cloud (Anthropic managed) and Microsoft Foundry; by-reference tool changes under `mid-conversation-tool-changes-2026-07-01` are documented for those and for Claude in Amazon Bedrock (`bedrock-mantle`) and Google Cloud Vertex AI. Where a beta is not available, treat those shapes as the table says: measure and decide, freeze and replay.

**Background and keep-tail compaction, the append-only way: on-demand compaction (beta `compact-2026-09-04`, `"compaction": {"type": "summarize"}`; the on-demand compaction page, `https://platform.claude.com/docs/en/build-with-claude/compaction-on-demand`).** Send a compaction request that carries exactly the `messages` of a request you already sent, on the conversation's model and under its `system`, `tools` and `thinking` settings, with the `compaction` field and a `max_tokens` large enough for a summary; send the beta header on it and on every request that carries the block. Exactly those messages, because the kept turns must directly follow the summarized messages and the first kept message must not be one the API would merge into the last summarized one (the same role, or a `role: "system"` message). A compaction request whose last assistant turn is still waiting on a tool result is rejected, so send the results first. Leave out `output_config.format`, `stop_sequences` and a `tool_choice` of type `any` or `tool` (the API rejects a compaction request that carries them), and never send `output_config.task_budget.remaining` on the compaction request or on any request that carries the block (a 400). The response holds one signed `compaction` block and nothing else (`stop_reason: "compaction"`). When no summary could be written there is no block: the response is still a 200 with empty `content`, and `stop_reason` is the summarization call's own - `max_tokens` (cut off), `model_context_window_exceeded` (no room for the summarization prompt), `refusal`, `tool_use`, or `end_turn` (no text) - so set `max_tokens` to 16,000 or more (on a streamed request, 64,000 at `xhigh` effort and the model's output limit at `max`), resend with more room or fewer messages as the reason suggests, or continue without one. Custom `instructions` replace the server's summarization prompt whole (a blank value counts as absent), so ask for text only and no tool call yourself; the summarizer reads the whole conversation either way, earlier thinking included (unlike threshold compaction with custom instructions on models with preserved thinking, which leaves earlier thinking out). Keep taking turns against the full history while it runs, and do not edit anything already sent.

On the first request after the block arrives, drop exactly the messages you sent to the compaction request from the front of the history and put the block first, as an `assistant` message of its own (the request that does this adopts the block; the API also accepts it as the first content block of the first kept message, and `prefix_diff.py` checks the kept turns only in the message-of-its-own form); everything appended since stays, thinking included, and keeps verifying. Keep nothing else from the dropped messages: summarized messages re-sent after the block can pass without an error - the model sees them twice, summary then verbatim - and on a model with preserved thinking the thinking already in them and after them becomes invalid, so drop them yourself. Keep the block first on every later request; to compact again, send `compaction` on a request that starts with the current block, and from then on send only the newest block (a request that carries more than one `compaction` block is a 400). Do not send `compaction` and `context_management` in the same request. Text instructions in `role: "system"` messages and `tool_addition` / `tool_removal` blocks that sat inside the summarized messages stop applying at adoption (tool changes excepted when the block carries `tool_changes` - next sentence): re-declare them in a `role: "system"` message on the first request that adopts the block, directly after that request's new `user` turn (which comes after the kept turns - a system message between the block and the kept turns breaks their thinking), and leave it there afterward. A per-message effort level set inside the summarized messages isn't carried over either: until a later message sets a level, turns run at the request's top-level `output_config.effort`, or the model's default if you don't set one. Where the compaction request also carried `inline-tools-2026-09-15`, the block records the summarized messages' net tool changes in a `tool_changes` field: send the block back unmodified, with that header on every request that includes it, and they carry over by themselves, so re-declare no tool change; a block without that field carries none, so re-declare as above. The block is accepted on any model that supports the beta, with any later `system` or `tools`, but the kept turns' thinking verifies only on a model that can read it, only if every compaction request since that thinking was produced ran on a model with preserved thinking, and only while `system` and `tools` stay what the compaction request had (except a `defer_loading: true` tool that nothing has referenced): changing either can invalidate the kept turns' thinking and has no other effect, so to change them without losing any, compact the whole conversation first (keeping no turns), then change them on the next request. Nothing before the block is sent, but the kept turns are still checked against the summarized messages as they stood when you sent the compaction request, so do not touch them in between; `prefix_diff.py` compares them against the earlier request by aligning on a kept thinking block both carry, and when the compaction request itself is in the capture it checks that request's `system` and `tools` against the conversation's, compares the adopting request's `system` and `tools` against that request, and checks that the dropped range is the messages it carried.

**Tool changes by value (beta `inline-tools-2026-09-15`; the Mid-conversation system messages and tool changes page, "Define tools in a message").** Keep `tools` exactly as the first request sent it, on every request, and make every later change by appending one `role: "system"` message: a `tool_addition` whose `tool` is `{"type": "tool_definition", "definition": {...}}` with the full `tools` entry (name, description, `input_schema`) inside `definition`, for a new tool or for a same-name tool whose description or schema changed - a different definition replaces the tool from that message on, an identical one changes nothing (safe to resend on a retry) - and a `tool_removal` by reference to withdraw one. Nothing already sent moves, so earlier thinking keeps verifying; rewording or deleting a definition message already sent is an edit like any other. The header also covers changes by reference, so you don't need to send `mid-conversation-tool-changes-2026-07-01` as well; the placement rules are the same, including no tool change directly after a paused assistant turn. A tool added this way may itself be `defer_loading: true` (inside `definition`); a tool already known at the first request belongs in `tools` with `defer_loading: true`, shown later by reference. Keep at least one non-deferred tool in `tools` (a tool search tool counts): if every tool is deferred, the request is a 400 unless it sends this beta's header and `messages` holds a `tool_addition` block, and then the first tool defined by value costs one full cache miss. `cache_control` goes on the block or in the definition, not both, and never on a deferred definition. Reusing a name for a different type of tool is a 400, and during the beta the computer use and browser use tools cannot be defined in a message - declare those in `tools` and add them by reference. A definition stays in the history after the tool is replaced or withdrawn, so a beta header that a dated tool `type` needs goes on every later request of the conversation. For an MCP connector server, add `mcp-client-2026-09-15` (Claude API and Claude Models on Google Cloud (Anthropic managed); in place of `mcp-client-2025-11-20`, which it includes): the `definition` can then be an `mcp_toolset` (connection details stay in `mcp_servers`), and a response for which the API fetched a server's tool list starts with one `mcp_tool_listing` block per server fetched (code that reads `content[0]` must skip them) - send the assistant message back as it came, those blocks included, keep the header on every request that carries one, and later requests reuse that list instead of asking the server again.

## Keep list - what never to flag

The scan and the diff will tempt you to report things the check does not care about. These stay out of the report (or go in a "checked, fine" line):

- Reordering tools in the `tools` array without changing them - compared as a name-keyed set.
- Adding a `defer_loading: true` tool that nothing has referenced yet.
- Adding, moving, or removing `cache_control` markers anywhere.
- Changing `model`, `max_tokens`, `temperature` and other sampling parameters, `tool_choice`, `metadata`, `stop_sequences`, `stream`, `service_tier`, `output_config` (including effort), or the `thinking` configuration itself - none is part of the compared prefix today (a model change triggers the separate model check, reported as `model_binding_mismatch`, not this one). Request headers are not part of it either, except that a beta which makes the API inject a tool server-side (code execution, the web-search fallback) changes the tool set with an identical body.
- String content versus a single text block of the same text; leading or trailing whitespace of a text block; whitespace-only text blocks; JSON key order; `1` versus `1.0`.
- A rotated or re-signed URL for an image or document that serves the same bytes.
- Removing thinking blocks from the start of the history (oldest first), from the end, or all of them - allowed, and the docs' "Leave out thinking" section documents all three. The kept blocks must stay an unbroken run of the original sequence; it costs the reasoning, not the validity of the kept blocks. Thinking blocks with no other block between them in a turn are checked together, so leave out all of them or none (`prefix_diff.py` doesn't test this). An assistant turn whose `tool_use` still awaits its `tool_result` should keep its thinking (that section asks for that). Two things are not on this list: removing a block from the middle, which invalidates every block after it, and putting a removed block back, which invalidates the blocks produced while it was gone.
- In a turn that holds a `fallback` block, leaving out the `thinking`, `redacted_thinking`, client-side `tool_use` and unpaired `server_tool_use` blocks before the final `fallback` block, from the first time the turn is sent back. The Refusals and fallback page ("Continuing the conversation") asks for this and has the full list. The `fallback` block stays where it appeared.
- Anything the API itself adds or rewrites server-side (server-side compaction, context editing, thinking clearing, its own injected text) - the check runs on the request as you sent it.
- Mid-conversation `role: "system"` messages and cleared turn-scoped messages that are left in place and replayed verbatim.

## Failure modes to avoid

- **Measuring on a slice that never replays thinking.** The first request of every conversation replays nothing; short turns may return no thinking block; a harness that strips thinking has nothing to check. Read the replayed-thinking count before the drop count, every run.
- **Counting entries instead of breaks.** A stale block re-fails on every later request. Report conversations with a first break and the turn it happened at; an entries-per-request number only ever goes up with conversation length.
- **Trusting the header over the body.** The diagnosis header is best-effort and unpublished; `input_transformations` is the contract. A drop with no header is still a drop; a header-only pipeline misses every drop where the header did not arrive.
- **Reading a header-only run as an enforcement test.** On a request that gets no error the header alone records failures as `thinking_mismatch_allowed` and drops nothing: good for finding edits in production, no measure of what enforcement costs. Set `prefix_mismatch_behavior` for that.
- **Misspelling the field.** Only `block_binding.prefix_mismatch_behavior` is the documented name; the probe removes any other key it finds under `block_binding` and says which; production code should write the documented name.
- **Reading the capture from the app's own objects.** A capture rebuilt from ORM or domain objects hides the re-serialization the check catches. Capture at the HTTP layer.
- **Replaying someone else's conversation.** A capture from another organization still gets its blocks dropped, but it is not diagnosed, and the drop teaches nothing about the harness. Replay with a key from the organization that produced the capture.
- **Bundling fixes.** Two causes fixed in one diff cannot be attributed or reverted separately. One cause per diff, re-measured each time.
- **Prescribing a compaction rewrite as if it were required.** Keep-tail and background compaction have no append-only client-side form without the `compact-2026-09-04` beta (on-demand compaction); measure the scheme the product has, choose `error` or `drop_block`, and record the decision. That choice does not contradict the stopgap warning in the next item: for a summary you write yourself, the docs' "If your own code summarizes or cuts older turns" says to remove the kept turns' thinking or send `drop_block`, and "What dropping thinking costs" counts a planned drop after your own summary among its uses.
- **Setting `drop_block` and calling it done.** The docs' "What dropping thinking costs": `"drop_block"` keeps requests succeeding, but it doesn't fix the edit, and Claude can spend more output tokens working out reasoning it can no longer read, on every turn if something changes on every turn, and dropping invalidates the prompt cache from the first dropped block onward. Use it while you fix a change, and for a planned drop such as after your own summary; don't leave it on to hide a change your code keeps making. The fix page adds that it can affect output quality and latency. The page says to run evals on your own workload before relying on `"drop_block"` (Step 2.4). Use `drop_block` to measure (Step 2) and as a recorded stopgap, count the responses in each session whose `input_transformations` has a `prefix_binding_mismatch` entry, and fix the edit.
- **Resending the refused body, or fixing a broken session per request.** The docs' "Handle the error in code" (the page on fixing the 400): retry once with the beta header and `prefix_mismatch_behavior: "drop_block"`, and store that choice with the session so every later request sends it too, including after a restart. Where the setting cannot be sent, where thinking is off, or after removing a secret, personal data or injected text (`"drop_block"` leaves that thinking in the stored history), the same page's "Remove the invalid thinking by hand" says to strip the block the error names and every later `thinking` and `redacted_thinking` block, and leave them out. If the history holds `role: "system"` messages or two messages of the same role in a row, strip every such block instead. A saved session that now fails on every request has the edit stored in it: the same remedy applies, thinking produced from then on stays valid as long as nothing before it changes again, and the edit still has to be found so new sessions do not hit it.
- **A library, proxy or gateway that rewrites what it forwards.** Its rewrites are edits its users cannot see or fix. Forward the caller's `anthropic-beta` values and `thinking.block_binding` unchanged and return `input_transformations` to them (an options schema that rejects unknown keys stops a caller from choosing `"drop_block"`); leave a `role: "system"` message where the caller put it - moving it into the top-level `system` field invalidates every thinking block in the conversation; turn tool use off with `tool_choice: {"type": "none"}`, never by removing `tools`; and do not hide the 400 - code that catches it, strips thinking and retries on the caller's behalf logs that it did.
- **A beta name that never arrives.** Beta names are the same on every platform that accepts them, but not every platform accepts every beta, and how they are sent differs (the Beta headers page, "Beta features on other platforms", `https://platform.claude.com/docs/en/api/beta-headers#beta-features-on-other-platforms`). Claude Platform on AWS, Microsoft Foundry, Google Cloud and Claude in Amazon Bedrock (`bedrock-mantle` endpoints) take them in the `anthropic-beta` header, as the Claude API does; Amazon Bedrock's InvokeModel API reads them from the request body, not from a header - list them in the body's `anthropic_beta` array, one name per element. To send several betas, put their names in one header, separated by commas: Google Cloud reads only one `anthropic-beta` header and ignores the rest. Without `thinking-binding-controls-2026-08-01` the response has no `input_transformations` and drops are silent, which is no evidence of a clean history.
- **Relaying the user's words as a system message on Claude Sonnet 5.5 or Claude Haiku 5.5.** The Mid-conversation system messages page: these models are trained to resist prompt injection through tool results, so they can treat a system message placed right after a tool result as untrusted text and ignore it. Append the user's words as a `text` block after the last `tool_result` in the same `user` message; keep harness notices, such as reminders, in a separate mid-conversation system message after that `user` message, and never put a notice and the user's words in the same block. Both forms are append-only, so the choice does not affect the check. Claude Sonnet 5.5 can also ignore your own instructions and reminders if they come after every tool result, so don't send a reminder after each one there.
- **Putting text other people can edit where Claude reads it as an instruction.** An instruction file that others can change (an `AGENTS.md` or `CLAUDE.md`), or stored memory, that your user would not expect Claude to trust goes only in a `tool_result` block, the first version included (the Change tools or instructions page, "Text that other people can edit"): not in a system message, which Claude follows as your own instruction, not in the text of a user message, and, in new conversations, not in `system`. Moving it into a `tool_result` is a safety fix; for conversations already running, see the next item. Tell Claude to read the file with a tool, without including its text; or, after the next user message, append the call yourself - an `assistant` message with a `tool_use` block for a declared file-reading tool, then directly a `user` message whose `tool_result` has the matching `tool_use_id` - leave both in place, and append a new pair with a new `id` for each new version. A file the user expects Claude to follow can go in a user message, and an instruction file that only you control can go in a system message.
- **Moving a file out of a running conversation.** Taking a file or stored memory out of the opening message, or out of `system`, is an edit that invalidates all the conversation's earlier thinking (observed 2026-12-16 on the Claude API: a 400 in `"error"` mode). Use the `tool_result` form from the start in new conversations. In a running one, either keep the opening message and `system` as last sent and append each new version as a `tool_use` / `tool_result` pair, which keeps the thinking produced since they last changed but leaves the old text where Claude reads it as an instruction (if they changed earlier in the conversation, also send `"drop_block"`, which needs `adaptive` thinking); or move the text and delete all earlier `thinking` and `redacted_thinking` blocks, once and between tool rounds, as a recorded strip. If the text holds a secret, injected text or personal data you must delete, remove that as the next item says. Adding the file-reading tool to `tools` is an edit too: append it with `defer_loading: true` and announce it with a `tool_addition` block (beta `mid-conversation-tool-changes-2026-07-01`). That needs a non-deferred tool already in `tools`; without one, take the second option and add a regular tool in the same request.
- **Keeping a secret to keep the thinking.** Safety and privacy come first. The Change tools or instructions page, "Remove secrets, personal data, or injected text": remove a secret or personal data you must delete from every message and summary that holds it, and from `system` and `tools`; for a tool result with injected instructions, replace the content with a short note and keep the `tool_result` block, because its `tool_use` needs one; if a compaction block holds the text, delete the block and start from your own summary. Then delete every `thinking` and `redacted_thinking` block after the first place the text appeared (all of them if it was in `system` or `tools`): each block can repeat the text, and you can't read or edit what is inside. `"drop_block"` is not enough, because it leaves those blocks in the stored history. After an injected result, check the tool calls made since and undo what you need to. This removal is not a finding to undo; if the harness redacts sent turns routinely, have it redact before the first send.
- **Shipping the fix into conversations already running.** A release that changes `system` or `tools` is a change in those conversations, and the fix that makes the code append-only can be one too. The Change tools or instructions page, "Save, resume, or fork a conversation": keep sending each running conversation the `system` and `tools` of its last successful request, because its newest thinking was produced after that version and going back to an earlier one makes that thinking invalid; use the new ones in new conversations. Keep a running conversation's opening message as last sent too; moving a file out of it or out of `system` is the exception (above). A tool removed or an instruction changed for safety reaches running conversations too, as an appended `tool_removal` block or system message. Don't keep sending a secret, injected text or personal data you must delete: remove it from `system` and `tools` in running conversations too, and delete all their thinking blocks. If each model in a conversation already has its own `system` or `tools`, keep each model's last version; that setup still fails where one model runs the prefix check on another's blocks ("Switching models mid-conversation", above), so send `"drop_block"` on that model's requests. It needs `adaptive` thinking; otherwise move to one shared `system` and `tools` and delete all earlier thinking once.
- **An unrecorded strip.** Stripping thinking after a 400 without making the strip deterministic and recorded re-sends the refused blocks on the next turn and fails again, every turn, for the rest of the conversation.
- **Leaving the production value unset.** Defaults differ by model and by surface; an unset field can mean the check is only recorded (`thinking_mismatch_allowed`), and a later request can get the 400 instead. Set it, and monitor the entries or the 400s.
- **Assuming no error today means none tomorrow.** Except on Claude Opus 5.6, Claude Sonnet 5.6, Claude Fable 5.2, Claude Mythos 5.2 and Claude Mythos 5.1, a request with the field unset might or might not get the 400 (on Bedrock and Vertex, the 400 applies to accounts and projects that first used Claude there on or after August 31, 2026; earlier ones might or might not get it). One result promises nothing about later requests, including ones moved to a new organization or cloud account. A harness whose edits went unnoticed can start returning 400s, so fix the edits, or set the field explicitly.
- **Mistaking the model check for this one.** `model_binding_mismatch` entries after a model switch are expected and unbilled; only `prefix_binding_mismatch` is a harness finding.
