# Prompt Caching - Design & Optimization

This file covers how to design prompt-building code for effective caching. For language-specific syntax, see the `## Prompt Caching` section in each language's README or single-file doc.

## The one invariant everything follows from

**Prompt caching is a prefix match. Any change anywhere in the prefix invalidates everything after it.**

The cache key is derived from the exact bytes of the rendered prompt up to each `cache_control` breakpoint. A single byte difference at position N - a timestamp, a reordered JSON key, a different tool in the list - invalidates the cache for all breakpoints at positions >= N.

Render order is: `tools` -> `system` -> `messages`. A breakpoint on the last system block caches both tools and system together.

Design the prompt-building path around this constraint. Get the ordering right and most caching works for free. Get it wrong and no amount of `cache_control` markers will help.

---

## Workflow for optimizing existing code

When asked to add or optimize caching:

1. **Trace the prompt assembly path.** Find where `system`, `tools`, and `messages` are constructed. Identify every input that flows into them.
2. **Classify each input by stability:**
   - Never changes -> belongs early in the prompt, before any breakpoint
   - Changes per-session -> belongs after the global prefix, cache per-session
   - Changes per-turn -> belongs at the end, after the last breakpoint
   - Changes per-request (timestamps, UUIDs, random IDs) -> **eliminate or move to the very end**
3. **Check rendered order matches stability order.** Stable content must physically precede volatile content. If a timestamp is interpolated into the system prompt header, everything after it is uncacheable regardless of markers.
4. **Place breakpoints at stability boundaries.** See placement patterns below.
5. **Audit for silent invalidators.** See anti-patterns table.

---

## Placement patterns

### Large system prompt shared across many requests

Put a breakpoint on the last system text block. If there are tools, they render before system - the marker on the last system block caches tools + system together.

```json
"system": [
  {"type": "text", "text": "<large shared prompt>", "cache_control": {"type": "ephemeral"}}
]
```

### Multi-turn conversations

Put a breakpoint on the last content block of the most-recently-appended turn. Each subsequent request reuses the entire prior conversation prefix. Earlier breakpoints remain valid read points, so hits accrue incrementally as the conversation grows.

```json
// Last content block of the last user turn
messages[-1].content[-1].cache_control = {"type": "ephemeral"}
```

### Shared prefix, varying suffix

Many requests share a large fixed preamble (few-shot examples, retrieved docs, instructions) but differ in the final question. Put the breakpoint at the end of the **shared** portion, not at the end of the whole prompt - otherwise every request writes a distinct cache entry and nothing is ever read.

```json
"messages": [{"role": "user", "content": [
  {"type": "text", "text": "<shared context>", "cache_control": {"type": "ephemeral"}},
  {"type": "text", "text": "<varying question>"}  // no marker - differs every time
]}]
```

### Mid-conversation system messages

**Claude Opus 5, Claude Opus 5.6, Claude Opus 5.5, Claude Opus 4.8, Claude Fable 5, Claude Fable 5.1, Claude Fable 5.2, Claude Mythos 5, Claude Mythos 5.1, Claude Mythos 5.2, Claude Sonnet 5.6, Claude Sonnet 5.5, and Claude Haiku 5.5; no beta header. Not available on Claude Sonnet 5** - use top-level `system` there. When an operator instruction arrives mid-conversation - a mode switch, updated context, dynamically injected state - send it as `{"role": "system", "content": "..."}` appended to `messages[]`, rather than editing top-level `system`. Editing top-level `system` changes the prefix ahead of the entire conversation history, so every cached turn is re-processed uncached; a `role: "system"` message sits after the history and leaves the cached prefix intact.

```json
// Top-level system stays byte-identical; new instruction goes after the cached history
"system": [{"type": "text", "text": "<stable core>", "cache_control": {"type": "ephemeral"}}],
"messages": [
  ...history,
  {"role": "user", "content": "..."},
  {"role": "system", "content": "Terse mode enabled - keep responses under 40 words."}
]
```

This is also the prompt-injection-safe replacement for embedding operator instructions as text inside a user turn (the `<system-reminder>` pattern): both have the same caching profile, but `role: "system"` is the non-spoofable operator channel, whereas text inside user/tool content can be forged by anything that writes to user-visible input.

Must follow a `role: "user"` message (or an `assistant` message ending in server-tool use), and must be either the last entry in `messages` or be followed by an `assistant` turn; cannot be `messages[0]` - use top-level `system` for the initial prompt. Claude Opus 5.6 might ignore one that follows tool results unless it names its source, so open the application's own text with a line such as "This app received the following while you were working." On Claude Sonnet 5.6, one placed right after a question that asks only for a calculation's result ("Number only") can make the model skip thinking and get it wrong, so put that text in the user message, before the question. Content is text-only. Decide from the model ID and the platform (`shared/platform-availability.md`) whether to send one, not by catching an error. Where they aren't supported, put the instruction in a user-turn `<system-reminder>` block.

**Per-turn reminders in a tool loop: turn-scoped messages, never deleted.** A reminder injected into history and removed on the next request is a history edit - the cache misses from that point and, on Claude Fable 5.2, Claude Mythos 5.2, Claude Fable 5.1, Claude Mythos 5.1, Claude Opus 5.6, Claude Opus 5.5, Claude Sonnet 5.6, Claude Sonnet 5.5, and Claude Haiku 5.5, every later thinking block is invalidated. Instead give the `role: "system"` message `clear_at: "next_user_message"` (beta `mid-conversation-system-clear-at-2026-08-21`; same models and platforms as mid-conversation system messages): it renders for one turn, then stays in the transcript cleared - costing no input tokens, not cache-eligible (`cache_control` on it is a 400; put the breakpoint on the preceding user turn), and still part of the prefix. Append a fresh copy after each `tool_result` message and leave earlier copies in place; without the beta, a `text` block after the `tool_result` blocks in the same user message, earlier copies kept. On Claude Sonnet 5.5, don't send either form after every tool result, because it can ignore them. Separately, per-message effort (beta `mid-conversation-output-config-2026-07-01`; Claude Fable 5.2, Claude Mythos 5.2, Claude Fable 5.1, Claude Mythos 5.1, Claude Opus 5, Claude Opus 5.6, Claude Opus 5.5, Claude Sonnet 5.6, Claude Sonnet 5.5, and Claude Haiku 5.5 with thinking on; platforms: `shared/platform-availability.md`): a `role: "system"` message with `content: []` and `output_config: {effort: ...}` changes effort for later turns (a change placed after a turn of only `tool_result` blocks waits for the next user turn with new input) **without** the messages-cache invalidation that a top-level `effort` change causes, and on its own is exempt from the placement rules (it is accepted anywhere, but add it after everything already sent and keep it in place; next to a message with content, both follow them) - see the Invalidation hierarchy below and `shared/model-migration.md` -> Migrating to Claude Fable 5.1 from Claude Fable 5 -> New API features.

### Prompts that change from the beginning every time

Don't cache. If the first 1K tokens differ per request, there is no reusable prefix. Adding `cache_control` only pays the cache-write premium with zero reads. Leave it off.

---

## Architectural guidance

These are the decisions that matter more than marker placement. Fix these first.

**Keep the system prompt frozen.** Don't interpolate "current date: X", "mode: Y", "user name: Z" into the system prompt - those sit at the front of the prefix and invalidate everything downstream. Inject dynamic context later in `messages` instead - as a `{"role": "system", ...}` message where supported (see § Mid-conversation system messages above), or as text in a user message otherwise. A message at turn 5 invalidates nothing before turn 5.

**Don't change tools or model mid-conversation.** Tools render at position 0; adding, removing, or reordering a tool invalidates the entire cache. Same for switching models (caches are model-scoped). If you need "modes", don't swap the tool set - give Claude a tool that records the mode transition, or pass the mode as message content. Serialize tools deterministically (sort by name).

**Fork operations must reuse the parent's exact prefix.** Side computations (summarization, compaction, sub-agents) often spin up a separate API call. If the fork rebuilds `system` / `tools` / `model` with any difference, it misses the parent's cache entirely. Copy the parent's `system`, `tools`, and `model` verbatim, then append fork-specific content at the end.

---

## Silent invalidators

When reviewing code, grep for these inside anything that feeds the prompt prefix:

| Pattern | Why it breaks caching |
|---|---|
| `datetime.now()` / `Date.now()` / `time.time()` in system prompt | Prefix changes every request |
| `uuid4()` / `crypto.randomUUID()` / request IDs early in content | Same - every request is unique |
| `json.dumps(d)` without `sort_keys=True` / iterating a `set` | Non-deterministic serialization -> prefix bytes differ |
| f-string interpolating session/user ID into system prompt | Per-user prefix; no cross-user sharing |
| Conditional system sections (`if flag: system += ...`) | Every flag combination is a distinct prefix |
| `tools=build_tools(user)` where set varies per user | Tools render at position 0; nothing caches across users |

Fix by moving the dynamic piece after the last breakpoint, making it deterministic, or deleting it if it's not load-bearing.

---

## API reference

```json
"cache_control": {"type": "ephemeral"}              // 5-minute TTL (default)
"cache_control": {"type": "ephemeral", "ttl": "1h"} // 1-hour TTL
```

- Max **4** `cache_control` breakpoints per request.
- Goes on any content block: system text blocks, tool definitions, message content blocks (`text`, `image`, `tool_use`, `tool_result`, `document`).
- Top-level `cache_control` on `messages.create()` auto-places on the last cacheable block - simplest option when you don't need fine-grained placement (§ Automatic vs explicit breakpoints).
- Caches are isolated per workspace on the Claude API, Claude Platform on AWS, and Microsoft Foundry (per organization on Amazon Bedrock and Google Cloud), and never shared across organizations. Traffic for the same prompt split across workspaces writes and reads separate entries - check this before blaming a low hit rate on the prompt.
- Minimum cacheable prefix is model-dependent. Shorter prefixes silently won't cache even with a marker - no error, just `cache_creation_input_tokens: 0`:

| Model | Minimum |
|---|---:|
| Claude Opus 5.6, Claude Opus 5.5, Claude Opus 5, Claude Fable 5, Claude Mythos 5, Claude Fable 5.1, Claude Mythos 5.1, Claude Fable 5.2, Claude Mythos 5.2, Claude Sonnet 5.6, Claude Sonnet 5.5 and Claude Haiku 5.5 (check the prompt caching docs before relying on their values) | 512 tokens |
| Opus 4.8, Claude Sonnet 5, Sonnet 4.6, Sonnet 4.5, Opus 4.1, Opus 4, Sonnet 4 | 1024 tokens |
| Opus 4.7, Mythos Preview, Haiku 3.5 | 2048 tokens |
| Opus 4.6, Opus 4.5, Haiku 4.5 | 4096 tokens |

**The minimum is not monotonic across generations** - 512 on the newest models, but 4096 on Opus 4.6/4.5 and Haiku 4.5. A 3K-token prompt caches on Claude Opus 5, Opus 4.8, and Sonnet 4.6, and silently won't on Opus 4.6 or Haiku 4.5. Claude Opus 5 halves the Opus 4.8 minimum (1024 -> 512), so prompts previously too short to cache now create entries with no code change.

These minimums apply on every platform where the model is available, but the docs also send Amazon Bedrock users to AWS's prompt caching documentation for per-model minimums, failure behavior, and usage-field names.

**Economics:** Cache reads cost ~0.1× base input price - **0.025× on Claude Fable 5.2 / Claude Mythos 5.2** ($0.20/MTok) **and Claude Fable 5.1 / Claude Mythos 5.1** ($0.25/MTok) and 0.05× on Claude Opus 5.6 / Claude Opus 5.5 ($0.20/MTok) and Claude Sonnet 5.6 / Claude Sonnet 5.5 ($0.10/MTok), which moves every break-even below proportionally. Cache writes cost **1.25× for 5-minute TTL, 2× for 1-hour TTL**. Break-even depends on TTL: with 5-minute TTL, two requests break even (1.25× + 0.1× = 1.35× vs 2× uncached); with 1-hour TTL, you need at least three requests (2× + 0.2× = 2.2× vs 3× uncached). The 1-hour TTL keeps entries alive across gaps in bursty traffic, but the doubled write cost means it needs more reads to pay off.

### Choosing the TTL

A cache read refreshes the entry's timer at no additional cost, on either TTL. The lifetime is measured from the **start** of the request that writes or reads the entry - generation time counts against it, so a 4-minute generation leaves about 1 minute for the next request to start before a 5-minute entry expires. Requests that share a prefix and start less than 5 minutes apart keep the 5-minute cache warm indefinitely - the 1-hour TTL buys nothing there except the doubled write price. Choose by the start-to-start gap between requests that share the prefix:

| Start-to-start gap between requests sharing the prefix | TTL |
|---|---|
| Under 5 minutes (continuous traffic; agent loops whose turns generate well under 5 minutes) | 5-minute - every request refreshes it; strictly cheaper |
| 5-60 minutes (a user who replies after 20 minutes; an agentic side-task or a generation that runs past 5 minutes between reads) | 1-hour - the only window where the 2× write pays off |
| Over an hour | Neither helps directly - re-warm on a schedule (§ Pre-warming the cache) or accept the cold miss |

**Claude Fable 5.2 / Claude Fable 5.1 (and the Mythos counterparts): a keep-alive is usually cheaper than the 1-hour TTL.** With cache reads at 0.025x on these models (versus 0.05x on Claude Opus 5.6 / Claude Opus 5.5 and Claude Sonnet 5.6 / Claude Sonnet 5.5, and 0.1x elsewhere - see Economics above) a miss is much more expensive *relative to a hit*, and a read is nearly free - so for the 5-60 minute gap, instead of paying the 2x write for the 1-hour TTL, stay on the default 5-minute TTL and, while idle, re-send the previous request with `max_tokens: 0` shortly before the entry would expire. That request refreshes the entry's timer and bills only a cheap cache read (no output tokens). At their prices this beats the 1-hour TTL unless pauses regularly approach an hour. `max_tokens: 0` follows § Pre-warming's rejected combinations; on these models the ones that can arise are `stream: true`, structured outputs, and Batches (forced `tool_choice` and `thinking.type: "enabled"` are already 400s here). Send the keep-alive with `stream` off - streaming is a transport option, not part of the cached prefix, so dropping it for this one request costs nothing - and where the request can't be reshaped that way, with structured outputs (`output_config.format`) or inside a Message Batches request, use the 1-hour TTL instead. The Cost Optimization page (`shared/live-sources.md`) has a cost comparison on a sample workload and an example keep-alive request.

On the Claude API, cache reads also do not count toward input-token rate limits on most models (Haiku 3.5 is the documented exception - see the rate-limits doc), so keeping entries alive across gaps can raise effective throughput as well as cut cost.

---

## Automatic vs explicit breakpoints

Automatic caching is a top-level `cache_control` field on the request, not on any content block. The system places the breakpoint on the last cacheable block and moves it forward as the conversation grows; if the last block isn't an eligible target it silently walks backward to the nearest eligible one, and skips caching if none is found. The automatic breakpoint defaults to the 5-minute TTL (the top-level field accepts `ttl: "1h"`) and consumes one of the 4 breakpoint slots. It composes with explicit markers in the same request, with two documented 400s: all 4 slots already taken by explicit markers, and an explicit marker on the last block whose TTL differs from the top-level field's (an explicit marker there with the same TTL makes automatic caching a no-op).

Automatic is the right default for multi-turn conversations - the multi-turn placement pattern above with no marker bookkeeping. Use explicit breakpoints when:

| Situation | Why automatic is the wrong tool |
|---|---|
| The prompt ends in unique per-request content (retrieved rows, per-request context, the one-off question) | The automatic breakpoint lands after the unique tail, so every request pays the write premium on bytes that are never read back - a pure surcharge. The signature: `cache_creation_input_tokens` on every request while `cache_read_input_tokens` never covers the full shared prefix. Put an explicit marker at the end of the shared portion instead (§ Shared prefix, varying suffix). |
| Sections change at different frequencies (tools never, context daily, conversation per-turn) | Automatic places exactly one breakpoint; multiple stability boundaries need explicit markers. |
| One block should be 1-hour TTL and another 5-minute | Per-block TTL requires explicit markers - and entries with the longer TTL must appear before shorter ones (a 1-hour entry must appear before any 5-minute entries). |
| A single turn appends more than 20 positions (consecutive tool_use runs, and tool_result runs, each collapse to one position) | The lookback can miss the previous entry - § 20-block lookback window. |
| A model or platform without automatic caching (check `shared/platform-availability.md`) | The top-level field is rejected there - use explicit markers only. |

**The robust combination for agent loops:** one explicit breakpoint on the last block of the static system prefix - the expensive shared part gets a guaranteed read point that survives whatever happens later in `messages` - plus top-level automatic caching for the growing conversation tail (where automatic caching is available - `shared/platform-availability.md`). If § Choosing the TTL puts you on the 1-hour TTL, set `ttl: "1h"` on the explicit marker as well as on the top-level field. Both default to 5 minutes, and a 1-hour automatic entry after a 5-minute marker breaks the ordering rule above: longer TTLs must come first. The reverse, a 1-hour marker with a 5-minute tail, is allowed.

---

## Verifying cache hits

The response `usage` object reports cache activity:

| Field | Meaning |
|---|---|
| `cache_creation_input_tokens` | Tokens written to cache this request (you paid the ~1.25× write premium) |
| `cache_read_input_tokens` | Tokens served from cache this request (you paid ~0.1×) |
| `input_tokens` | Tokens processed at full price (not cached) |

If `cache_read_input_tokens` is zero across repeated requests with identical prefixes, a silent invalidator is at work - diff the rendered prompt bytes between two requests to find it.

**`input_tokens` is the uncached remainder only.** Total prompt size = `input_tokens + cache_creation_input_tokens + cache_read_input_tokens`. If your agent ran for hours but `input_tokens` shows 4K, the rest was served from cache - check the sum, not the single field.

Language-specific access: `response.usage.cache_read_input_tokens` (Python/TS/Ruby/Rust), `$message->usage->cacheReadInputTokens` (PHP), `resp.Usage.CacheReadInputTokens` (Go/C#), `.usage().cacheReadInputTokens()` (Java).

**Verify after every change, not just at setup.** The costliest caching failure in production is silent: requests keep succeeding, the bill is just higher - no error, nothing announces it. The typical shape is a regression, not a bad first implementation: caching works when written, then a later change to prompt assembly (a new dynamic field in the system prompt, a history-rewriting feature, a tool list that stopped being deterministic) misses on every request and goes unnoticed for months. The `usage` fields are the only ground truth that caching is working. Re-check them whenever prompt-assembly code changes, and prefer a standing check - an integration-test assertion that a second identical request shows `cache_read_input_tokens > 0`, or monitoring on the usage fields - over a one-time look.

**The healthy-loop signature.** Writes bill only the delta past the highest cache hit, so in a steady multi-turn loop each request should read everything accumulated so far and write only what the last turn added:

- `cache_read_input_tokens` - the whole prior prefix; grows turn over turn
- `cache_creation_input_tokens` - roughly the previous assistant output plus the newly appended input; small relative to the conversation
- `input_tokens` - just the tail after the last breakpoint

If `cache_creation_input_tokens` is instead near the full conversation size on every request, either the prefix is being rewritten upstream of the breakpoint, or the write is happening for a reason payload diffing and cache diagnostics can't localize - with thinking enabled on a model that strips prior-turn thinking blocks the invalidation is server-side (§ Invalidation hierarchy), and a single turn that appends more than 20 positions (parallel tool-call runs collapse to one position - § 20-block lookback window) pushes the previous entry out of the lookback so every request rewrites the whole conversation with byte-identical payloads (§ 20-block lookback window). Rule both show-nothing cases out first from the model and the turn shape. Reads can only land on positions where a previous request wrote a breakpoint, so the usage fields say *that* the prefix broke (reads collapse, often to zero) but not where - the payload diff or cache diagnostics below localizes the exact point.

**Finding the invalidator.** Log several consecutive request payloads (the full JSON body) and diff adjacent pairs. In a growing conversation, adjacent payloads legitimately differ at the end (the newly appended turn); what must be byte-identical is the overlap - the previous request's prompt should reappear unchanged as a prefix of the next. Strip `cache_control` markers before diffing: the moving marker always differs between adjacent requests and is not an invalidator (previously-marked blocks are still cache hits). The first remaining divergence inside the overlapping region is the invalidation point. This catches the class of bug code review misses - nondeterministic serialization, a library reordering keys or fields, a value that changes between requests but not within one. Where the platform has it, cache diagnostics does this comparison server-side once you opt in: include a `diagnostics` object on **every** request, with `previous_message_id: null` on the first and the previous response's `id` after that. On later turns, `diagnostics.cache_miss_reason.type` names where the two requests diverged (model, system, tools, or message history). `previous_message_not_found` (typically because the previous request left the object out, ran in another workspace, or is too old) and `unavailable` mean no comparison was made. `diagnostics: null` means nothing diverged before the last breakpoint, not that the cache hit, and `{"cache_miss_reason": null}` means the comparison wasn't ready, so check the next turn. No payload logging needed. Availability: `shared/platform-availability.md`.

**Unexplained writes:** `usage.cache_creation` breaks `cache_creation_input_tokens` down by TTL (`ephemeral_5m_input_tokens` / `ephemeral_1h_input_tokens`). Server tools such as web search automatically insert a 5-minute cache write after tool results when the request already uses caching - writes at a position you didn't mark; expected behavior, not an invalidator.

---

## Invalidation hierarchy

Not every parameter change invalidates everything. The API has three cache tiers, and changes only invalidate their own tier and below:

| Change | Tools cache | System cache | Messages cache |
|---|:---:|:---:|:---:|
| Tool definitions (add/remove/reorder) | No | No | No |
| Model switch | No | No | No |
| `speed`, web-search, citations toggle | Yes | No | No |
| System prompt content | Yes | No | No |
| `tool_choice`, images | Yes | Yes | No |
| `thinking` or `effort` change | model-specific | model-specific | No |
| Message content | Yes | Yes | No |

Implication: you can change `tool_choice` per-request without losing the tools+system cache, and message-content changes never touch it. Thinking and `effort` changes always invalidate the messages cache, and on models that render the thinking configuration ahead of tools and system they invalidate those caches too - pin thinking and effort settings per route rather than varying them per request. Only tool-definition and model changes force a full rebuild on every model.

**Three of these rows have a cache-preserving escape hatch** - the tools row, the system-prompt row, and (on Claude Fable 5.2 / Claude Mythos 5.2 / Claude Fable 5.1 / Claude Mythos 5.1 / Claude Opus 5.6 / Claude Opus 5.5 / Claude Opus 5 / Claude Sonnet 5.6 / Claude Sonnet 5.5 / Claude Haiku 5.5) the `effort` row - each by moving the change out of the top-level request and into a system message inside `messages[]`, after the cached prefix. The inject-then-delete reminder pattern has its own hatch: a text block appended after the `tool_result` blocks in the user message, never deleted. **Availability differs per row** - they are not gated together:

| Top-level change that invalidates | Cache-preserving form | Available on |
|---|---|---|
| Tool definitions (add/remove) | `tool_addition` / `tool_removal` blocks - see `shared/tool-use-concepts.md` § Mid-conversation tool changes | Claude Opus 5, Claude Opus 5.6, Claude Opus 5.5, Claude Opus 4.8, Claude Fable 5, Claude Fable 5.1, Claude Fable 5.2, Claude Mythos 5, Claude Mythos 5.1, Claude Mythos 5.2, Claude Sonnet 5.6, Claude Sonnet 5.5, Claude Haiku 5.5 (not Claude Sonnet 5), behind `mid-conversation-tool-changes-2026-07-01` or `inline-tools-2026-09-15` |
| System prompt content | A `{"role": "system", "content": "..."}` message - see § Mid-conversation system messages above | Claude Opus 5, Claude Opus 5.6, Claude Opus 5.5, Claude Opus 4.8, Claude Fable 5, Claude Fable 5.1, Claude Fable 5.2, Claude Mythos 5, Claude Mythos 5.1, Claude Mythos 5.2, Claude Sonnet 5.6, Claude Sonnet 5.5, Claude Haiku 5.5, no beta header |
| Per-turn reminder (inject, then delete next request) | A turn-scoped `clear_at: "next_user_message"` system message, left in the transcript - see § Mid-conversation system messages above (without the beta: a text block after the `tool_result` blocks, earlier copies kept) | Same models as mid-conversation system messages, behind `mid-conversation-system-clear-at-2026-08-21` |
| `effort` change | A `{"role": "system", "content": [], "output_config": {"effort": ...}}` message - see `shared/model-migration.md` -> Migrating to Claude Fable 5.1 from Claude Fable 5 | Claude Fable 5.2, Claude Mythos 5.2, Claude Fable 5.1, Claude Mythos 5.1, Claude Opus 5.6, Claude Opus 5.5, Claude Opus 5, Claude Sonnet 5.6, Claude Sonnet 5.5 and Claude Haiku 5.5 (thinking on only), behind `mid-conversation-output-config-2026-07-01` |
| Dropped thinking blocks (any block the API drops on that request: for example one replayed to a model that can't read it - no model released earlier reads Claude Fable 5.2's or Claude Mythos 5.2's, and `shared/model-migration.md` says who reads the others' - or a history-editing-check `drop_block`) | None - the API drops the block on that request and the messages cache changes from its position onward; tools and system caches are intact. Blocks the receiving model can read, passed back unchanged, keep the cache intact | - |

Model switch has no escape hatch: caches are model-scoped. Keep the main loop on one model and spawn a subagent for cheaper sub-tasks (see `agent-design.md` § Caching for Agents).

**Thinking blocks and the messages cache (model-specific).** On Claude Fable 5, Claude Fable 5.1, Claude Fable 5.2, Claude Mythos 5, Claude Mythos 5.1, Claude Mythos 5.2, Mythos Preview, Opus 4.5 and later (Claude Opus 5.6 included), Sonnet 4.6 and later, and Claude Haiku 5.5, previous-turn thinking blocks are preserved by default, so passing a regular (non-tool-result) user message with thinking enabled leaves the messages cache valid. On earlier Opus and Sonnet models and Haiku models through Haiku 4.5, that same request strips previously-cached thinking blocks from context, and every message after the first stripped block falls out of cache - in an agent loop this shows up as a `cache_creation_input_tokens` spike on turns where a plain user message follows tool use. (Toggling thinking on/off between requests is a separate, all-models invalidator of the messages cache - see the hierarchy table above. Changing `output_config.effort` behaves the same as changing thinking parameters; setting the model's default effort explicitly is equivalent to omitting it, so pinning the default costs nothing.)

---

## 20-block lookback window

Each breakpoint walks backward **at most 20 positions** to find a prior cache entry. On the Claude API a run of consecutive `tool_use` blocks counts as one position, and so does a run of consecutive `tool_result` blocks, so a turn with many *parallel* tool calls doesn't push the previous request's entry out of the window; a turn that adds more than 20 positions of other content (long sequential tool loops, many text/image blocks) still can - the next request's breakpoint won't find the previous cache and silently misses.

Fix: place an intermediate breakpoint every ~15 positions in long turns, or put the marker on a block that's within 20 positions of the previous turn's last cached block.

---

## Concurrent-request timing

A cache entry becomes readable only after the first response **begins streaming**. N parallel requests with identical prefixes all pay full price - none can read what the others are still writing.

For fan-out patterns: send 1 request, await the first streamed token (not the full response), then fire the remaining N-1. They'll read the cache the first one just wrote.

The same arithmetic shapes multi-agent designs: N parallel workers each assembling a slightly different prompt over the same context write N separate cache entries and read none of each other's. When input cost dominates, fewer lanes over a byte-identical shared prefix - or one worker making N sequential passes - turn those writes into reads.

## Pre-warming the cache

To eliminate the cache-miss latency on the *first* real request, send a **`max_tokens: 0`** request at startup (or on an interval). The API runs prefill - writing the cache at your `cache_control` breakpoint - and returns immediately with `content: []`, `stop_reason: "max_tokens"`, and a populated `usage` block (zero output tokens billed; normal cache-write charge on `cache_creation_input_tokens`).

**When to pre-warm** - pre-warming trades a cache-write charge *now* for lower TTFT on the *next* real request. It's worth it when all three hold: (a) first-request latency is user-visible (chat/voice/interactive - not background jobs), (b) the shared prefix is large enough that a cold write is noticeably slow, and (c) there's a moment *before* traffic to fire it - app startup, worker boot, post-deploy, start of a scheduled window.

| Skip pre-warming when... | Because |
|---|---|
| Traffic is continuous (requests <= TTL apart) | The first real request warms the cache and every subsequent one hits it; a separate warm call is a pure extra write |
| The prefix is small or below the cacheable minimum | The cold-write penalty is negligible |
| The prefix varies per request/user | Nothing shared to pre-warm |
| You'd pre-warm many distinct prefixes speculatively | Each is a ~1.25× write; cost can exceed the latency you save |

**Scheduled re-warms:** only needed when traffic has gaps longer than the TTL. If real requests arrive more often than every 5 minutes, they keep the cache warm on their own - don't add an interval re-warm. For bursty traffic with long idle gaps, either re-warm just under the TTL or switch to `ttl: "1h"` and re-warm less often.

```python
client.messages.create(
    model="claude-opus-5-6",
    max_tokens=0,
    # Example values - send the same thinking and effort settings as your real traffic (see below)
    thinking={"type": "adaptive"},
    output_config={"effort": "high"},
    system=[{
        "type": "text",
        "text": SYSTEM_PROMPT,
        "cache_control": {"type": "ephemeral"},
    }],
    messages=[{"role": "user", "content": "warmup"}],
)
```

**Breakpoint placement:** put `cache_control` on the **last block shared with the real request** (the system prompt or tool definitions) - **not** on the placeholder user message, and **not** via top-level automatic caching (which would key the cache to the placeholder). The placeholder can be any non-whitespace string; it's read during prefill but never answered.

**Match the real traffic's thinking and effort settings.** Both are rendered into the prompt (see § Invalidation hierarchy), so a pre-warm with different settings can write a cache entry your real traffic never hits. For adaptive-thinking traffic, send the same `thinking` and `effort` values in the pre-warm. Traffic that uses extended thinking (`thinking.type: "enabled"`, accepted only on Claude 4.6 and earlier models and on Claude Mythos Preview) can't be matched, because `max_tokens: 0` rejects that setting (see Rejected combinations below). Whether a pre-warm still helps that traffic depends on where the model renders the thinking configuration, which the docs don't state per model - check `cache_read_input_tokens` on the first real request.

**Rejected combinations:** `max_tokens: 0` is an `invalid_request_error` with `stream: true`, `thinking.type: "enabled"`, `output_config.format`, `tool_choice` of `{"type":"tool"}` or `{"type":"any"}`, or inside a Message Batches request.

**TTL still applies** - re-warm at least every 5 minutes for the default cache, or use the 1-hour TTL. This replaces the older `max_tokens: 1` workaround (no single-token reply to discard, no output tokens billed, intent is unambiguous).
