# Token Counting

Use the `count_tokens` endpoint (`POST /v1/messages/count_tokens`) for accurate
token counts against Claude models. Token counts are **model-specific** - pass
the same model ID you'll use for inference.

**Do not use `tiktoken`.** It's OpenAI's tokenizer. It undercounts Claude
tokens by ~15-20% on typical text, and by much more on code or non-English
input. Any estimate from `tiktoken`, `gpt-tokenizer`, or similar is wrong for
Claude.

## Count a file or string

```python
from anthropic import Anthropic

client = Anthropic()
resp = client.messages.count_tokens(
    model="claude-opus-5-6",
    messages=[{"role": "user", "content": open("CLAUDE.md").read()}],
)
print(resp.input_tokens)
```

TypeScript: `await client.messages.countTokens({model, messages})` ->
`.input_tokens`. See `{lang}/claude-api/README.md` for other SDKs.

## CLI

```sh
ant messages count-tokens --model claude-opus-5-6 \
  --message '{role: user, content: "@./CLAUDE.md"}' \
  --transform input_tokens -r
```

## Diffing a file across two versions

The endpoint is stateless - count each version separately and subtract:

```python
from anthropic import Anthropic
import subprocess

client = Anthropic()
def count(text: str) -> int:
    return client.messages.count_tokens(
        model="claude-opus-5-6",
        messages=[{"role": "user", "content": text}],
    ).input_tokens

before = subprocess.check_output(["git", "show", "HEAD:CLAUDE.md"], text=True)
after = open("CLAUDE.md").read()
print(count(after) - count(before))
```

Full docs: see the Token Counting entry in `shared/live-sources.md`.
