# Claude API - TypeScript

| Feature | Namespace | Key types / call |
|---|---|---|
| User profiles | non-beta | `client.userProfiles.create(...)` / `.retrieve(id)` / `.list()`. Pass the returned profile id as `user_profile_id` on `client.messages.create`. |

## Installation

```bash
npm install @anthropic-ai/sdk
```

> **Reading local files (ESM):** `__dirname` and `__filename` are **undefined** in ES modules - using either throws `ReferenceError: __dirname is not defined` at runtime. For cwd-relative reads, pass the bare relative path (`fs.readFileSync("./sample.png")`). For script-relative paths, derive the directory from `import.meta.url`: `const here = path.dirname(fileURLToPath(import.meta.url))`. Never write `path.join(__dirname, ...)` in an ESM `.ts` file.

## Client Initialization

```typescript
import Anthropic from "@anthropic-ai/sdk";

// Default - resolves credentials from the environment:
// ANTHROPIC_API_KEY, or ANTHROPIC_AUTH_TOKEN, or an `ant auth login` profile.
// Prefer this for local dev; don't hardcode a key.
const client = new Anthropic();

// Explicit API key (only when you must inject a specific key)
const client = new Anthropic({ apiKey: "your-api-key" });

const client = new Anthropic({ defaultHeaders: { "anthropic-workspace-id": "wrkspc_..." } }); // key not scoped to one workspace
```

---

## Basic Message Request

```typescript
const response = await client.messages.create({
  model: "claude-opus-5-6",
  max_tokens: 16000,
  messages: [{ role: "user", content: "What is the capital of France?" }],
});
// response.content is ContentBlock[] - a discriminated union. Narrow by .type
// before accessing .text (TypeScript will error on content[0].text without this).
for (const block of response.content) {
  if (block.type === "text") {
    console.log(block.text);
  }
}
```

---

## System Prompts

```typescript
const response = await client.messages.create({
  model: "claude-opus-5-6",
  max_tokens: 16000,
  system:
    "You are a helpful coding assistant. Always provide examples in Python.",
  messages: [{ role: "user", content: "How do I read a JSON file?" }],
});
```

### Mid-conversation system messages (model-gated)

For operator instructions that arrive mid-conversation (mode switches, injected state), append `{role: "system", ...}` to `messages` instead of editing top-level `system` - this preserves the cached prefix and carries operator authority. Must follow a user message (or an `assistant` message ending in server-tool use), and must be either the last entry in `messages` or be followed by an `assistant` turn; cannot be `messages[0]`. Unsupported models return a 400 (`role 'system' is not supported on this model`). See `shared/prompt-caching.md` for when to use this vs. top-level `system`.

```typescript
// No beta header needed - use regular client.messages.create.
const response = await client.messages.create({
  model: MODEL_ID, // must support mid-conversation system messages
  max_tokens: 16000,
  system: [
    { type: "text", text: STABLE_SYSTEM, cache_control: { type: "ephemeral" } },
  ],
  messages: [
    ...history,
    { role: "user", content: userMessage },
    { role: "system", content: "Terse mode enabled - keep responses under 40 words." },
  ],
});
```

---

## Vision (Images)

### URL

```typescript
const response = await client.messages.create({
  model: "claude-opus-5-6",
  max_tokens: 16000,
  messages: [
    {
      role: "user",
      content: [
        {
          type: "image",
          source: { type: "url", url: "https://example.com/image.png" },
        },
        { type: "text", text: "Describe this image" },
      ],
    },
  ],
});
```

### Base64

```typescript
import fs from "fs";

const imageData = fs.readFileSync("image.png").toString("base64");

const response = await client.messages.create({
  model: "claude-opus-5-6",
  max_tokens: 16000,
  messages: [
    {
      role: "user",
      content: [
        {
          type: "image",
          source: { type: "base64", media_type: "image/png", data: imageData },
        },
        { type: "text", text: "What's in this image?" },
      ],
    },
  ],
});
```

---

## Prompt Caching

**Caching is a prefix match** - any byte change anywhere in the prefix invalidates everything after it. For placement patterns, architectural guidance (frozen system prompt, deterministic tool order, where to put volatile content), and the silent-invalidator audit checklist, read `shared/prompt-caching.md`.

### Automatic Caching (Recommended)

Use top-level `cache_control` to automatically cache the last cacheable block in the request:

```typescript
const response = await client.messages.create({
  model: "claude-opus-5-6",
  max_tokens: 16000,
  cache_control: { type: "ephemeral" }, // auto-caches the last cacheable block
  system: "You are an expert on this large document...",
  messages: [{ role: "user", content: "Summarize the key points" }],
});
```

### Manual Cache Control

For fine-grained control, add `cache_control` to specific content blocks:

```typescript
const response = await client.messages.create({
  model: "claude-opus-5-6",
  max_tokens: 16000,
  system: [
    {
      type: "text",
      text: "You are an expert on this large document...",
      cache_control: { type: "ephemeral" }, // default TTL is 5 minutes
    },
  ],
  messages: [{ role: "user", content: "Summarize the key points" }],
});

// With explicit TTL (time-to-live)
const response2 = await client.messages.create({
  model: "claude-opus-5-6",
  max_tokens: 16000,
  system: [
    {
      type: "text",
      text: "You are an expert on this large document...",
      cache_control: { type: "ephemeral", ttl: "1h" }, // 1 hour TTL
    },
  ],
  messages: [{ role: "user", content: "Summarize the key points" }],
});
```

### Verifying Cache Hits

```typescript
console.log(response.usage.cache_creation_input_tokens); // tokens written to cache (~1.25x cost)
console.log(response.usage.cache_read_input_tokens);     // tokens served from cache (~0.1x cost)
console.log(response.usage.input_tokens);                // uncached tokens (full cost)
```

If `cache_read_input_tokens` is zero across repeated identical-prefix requests, a silent invalidator is at work - `Date.now()` or a UUID in the system prompt, non-deterministic key ordering, or a varying tool set. See `shared/prompt-caching.md` for the full audit table.

---

## Extended Thinking

> **Fable / Mythos 5/5.1/5.2, Opus 4.6+, and Sonnet 4.6+:** Use adaptive thinking. `budget_tokens` is removed on Fable / Mythos 5/5.1/5.2, Opus 4.7+, and Sonnet 5+ (400 if sent); deprecated on Opus 4.6 and Sonnet 4.6.
> **Claude Opus 5.6, Claude Sonnet 5.6, Claude Opus 5.5:** thinking is always on - omit `thinking` (or send `{ type: "adaptive" }`, which is equivalent); `{ type: "disabled" }` returns a 400 at every effort, as does a thinking budget. Control depth with `output_config.effort` instead - the default is `medium` on these, where Claude Opus 5 defaults to `high`.
> **Claude Opus 5:** thinking is on by default - omitting `thinking` runs adaptive (`{ type: "adaptive" }` is equivalent), unlike Opus 4.8/4.7 where omitting it meant no thinking. `{ type: "disabled" }` is accepted only at effort `high` or lower; pairing it with `xhigh`/`max` returns a 400.
> **Claude Haiku 5.5:** adaptive thinking only, on by default; `budget_tokens` returns a 400.
> **Older models:** Use `thinking: {type: "enabled", budget_tokens: N}` (must be < `max_tokens`, min 1024).

```typescript
// Fable / Mythos 5/5.1/5.2 / Opus 4.6+: adaptive thinking (recommended)
const response = await client.messages.create({
  model: "claude-opus-5-6",
  max_tokens: 16000,
  thinking: { type: "adaptive", display: "summarized" }, // display opt-in: default is omitted (empty thinking text) on Fable 5/5.1/5.2, Mythos 5/5.1/5.2, Opus 4.7+, and Sonnet 5+
  output_config: { effort: "high" }, // low | medium | high | xhigh | max
  messages: [
    { role: "user", content: "What is 27 * 453?" },
  ],
});

for (const block of response.content) {
  if (block.type === "thinking") {
    console.log("Thinking:", block.thinking);
  } else if (block.type === "text") {
    console.log("Response:", block.text);
  }
}
```

---

## Error Handling

Use the SDK's typed exception classes - never check error messages with string matching:

```typescript
import Anthropic from "@anthropic-ai/sdk";

try {
  const response = await client.messages.create({...});
} catch (error) {
  if (error instanceof Anthropic.BadRequestError) {
    console.error("Bad request:", error.message);
  } else if (error instanceof Anthropic.AuthenticationError) {
    console.error("Invalid API key");
  } else if (error instanceof Anthropic.RateLimitError) {
    console.error("Rate limited - retry later");
  } else if (error instanceof Anthropic.APIError) {
    console.error(`API error ${error.status}:`, error.message);
  }
}
```

All classes extend `Anthropic.APIError` with a typed `status` field. Check from most specific to least specific. See [shared/error-codes.md](../../shared/error-codes.md) for the full error code reference.

---

## Multi-Turn Conversations

The API is stateless - send the full conversation history each time (unless you use a message thread: `shared/message-threads.md`). Use `Anthropic.MessageParam[]` to type the messages array:

```typescript
const messages: Anthropic.MessageParam[] = [
  { role: "user", content: "My name is Alice." },
  { role: "assistant", content: "Hello Alice! Nice to meet you." },
  { role: "user", content: "What's my name?" },
];

const response = await client.messages.create({
  model: "claude-opus-5-6",
  max_tokens: 16000,
  messages: messages,
});
```

**Rules:**

- Consecutive same-role messages are allowed - the API combines them into a single turn
- First message must be `user`
- Use SDK types (`Anthropic.MessageParam`, `Anthropic.Message`, `Anthropic.Tool`, etc.) for all API data structures - don't redefine equivalent interfaces

---

### Compaction (long conversations)

> **Beta, Fable / Mythos 5/5.1/5.2, Opus 4.6+, and Sonnet 4.6+.** When input tokens reach the compaction trigger (default 150K), compaction automatically summarizes earlier context server-side. The API returns a `compaction` block; you must pass it back on subsequent requests - append `response.content`, not just the text.

```typescript
import Anthropic from "@anthropic-ai/sdk";

const client = new Anthropic();
const messages: Anthropic.Beta.BetaMessageParam[] = [];

async function chat(userMessage: string): Promise<string> {
  messages.push({ role: "user", content: userMessage });

  const response = await client.beta.messages.create({
    betas: ["compact-2026-01-12"],
    model: "claude-opus-5-6",
    max_tokens: 16000,
    messages,
    context_management: {
      edits: [{ type: "compact_20260112" }],
    },
  });

  // Append full content - compaction blocks must be preserved
  messages.push({ role: "assistant", content: response.content });

  const textBlock = response.content.find(
    (b): b is Anthropic.Beta.BetaTextBlock => b.type === "text",
  );
  return textBlock?.text ?? "";
}

// Compaction triggers automatically when context grows large
console.log(await chat("Help me build a Python web scraper"));
console.log(await chat("Add support for JavaScript-rendered pages"));
console.log(await chat("Now add rate limiting and error handling"));
```

---

## Stop Reasons

The `stop_reason` field in the response indicates why the model stopped generating:

| Value           | Meaning                                                         |
| --------------- | --------------------------------------------------------------- |
| `end_turn`      | Claude finished its response naturally                          |
| `max_tokens`    | Hit the `max_tokens` limit - increase it or use streaming       |
| `stop_sequence` | Hit a custom stop sequence                                      |
| `tool_use`      | Claude wants to call a tool - execute it and continue           |
| `pause_turn`    | Model paused and can be resumed (agentic flows)                 |
| `refusal`       | Claude refused for safety reasons - check `stop_details`        |
| `schema_enforcement_failed` | Output never matched your schema - discard it, run no tools |

### Structured Stop Details

When `stop_reason` is `"refusal"`, the response includes a `stop_details` object with structured information about the refusal:

```typescript
if (response.stop_reason === "refusal" && response.stop_details) {
  console.log(`Category: ${response.stop_details.category}`); // e.g. "cyber", "bio", "reasoning_extraction", "frontier_llm", or null - see docs for the full set
  console.log(`Explanation: ${response.stop_details.explanation}`);
}
```

### Refusal Fallbacks (Claude Fable 5.2) - opt in by default

Fallbacks are **opt-in**: without them a refused request simply stops. Include the server-side `fallbacks` parameter in `claude-fable-5-2` code by default - on a policy decline the API re-runs the same request on the fallback model inside the same call. A mid-stream decline is billed at normal rates, and the rescue bills at the fallback model's own rates, with cache repricing applied automatically; for a decline before any output, see [How refusals are billed](https://platform.claude.com/docs/en/build-with-claude/refusals-and-fallback#how-refusals-are-billed).

```typescript
const response = await client.beta.messages.create({
  model: "claude-fable-5-2",
  max_tokens: 16000,
  betas: ["server-side-fallback-2026-07-01"],
  fallbacks: [{ model: "claude-opus-4-8" }],
  messages: [{ role: "user", content: "..." }],
});

// Switch points: one fallback block per model that ran and declined this turn
for (const block of response.content) {
  if (block.type === "fallback") {
    console.log(`${block.from.model} declined; ${block.to.model} continued`);
  }
}

// Served-by signal - covers sticky turns, which carry no fallback block.
// Pair with stop_reason: the fallback model can itself refuse.
const fallbackRan = (response.usage.iterations ?? []).some(
  (entry) => entry.type === "fallback_message",
);
if (fallbackRan && response.stop_reason !== "refusal") {
  console.log(`Served by ${response.model}`);
}
```

A `stop_reason: "refusal"` on the final response means the whole chain refused. This array form takes `server-side-fallback-2026-06-01` or `-2026-07-01`; the `fallbacks: "default"` scalar form needs `-2026-07-01` (see `shared/model-migration.md` -> Migrating to Claude Opus 5 -> New API features). Any other `server-side-fallback-*` value returns a 400. The Batches API rejects the parameter. It is unavailable on Amazon Bedrock, Vertex AI and Microsoft Foundry, and the docs don't list it for Claude Platform on AWS - register the client-side `betaRefusalFallbackMiddleware` on the client there instead. Full semantics (sticky routing, billing, streaming, echoing fallback turns back): `shared/model-migration.md` -> Migrating to Claude Fable 5.1 -> `refusal` stop reason.

---

## Cost Optimization Strategies

### 1. Use Prompt Caching for Repeated Context

```typescript
// Automatic caching (simplest - caches the last cacheable block)
const response = await client.messages.create({
  model: "claude-opus-5-6",
  max_tokens: 16000,
  cache_control: { type: "ephemeral" },
  system: largeDocumentText, // e.g., 50KB of context
  messages: [{ role: "user", content: "Summarize the key points" }],
});

// First request: full cost
// Subsequent requests: ~90% cheaper for cached portion
```

### 2. Use Token Counting Before Requests

```typescript
const countResponse = await client.messages.countTokens({
  model: "claude-opus-5-6",
  messages: messages,
  system: system,
});

const estimatedInputCost = countResponse.input_tokens * 0.000004; // $4/1M tokens
console.log(`Estimated input cost: $${estimatedInputCost.toFixed(4)}`);
```
