# Message Batches API - TypeScript

The Batches API (`POST /v1/messages/batches`) processes Messages API requests asynchronously at 50% of standard prices.

## Key Facts

- Up to 100,000 requests or 256 MB per batch
- Most batches complete within 1 hour; maximum 24 hours
- Results available for 29 days after creation
- 50% cost reduction on all token usage
- Most Messages API features supported (vision, tools, caching, etc.); a batch request can't set `stream`, `speed`, `fallbacks` or `max_tokens: 0`, or use async tools (the wait tool, or `status` on a `tool_result`)

---

## Create a Batch

```typescript
import Anthropic from "@anthropic-ai/sdk";

const client = new Anthropic();

const messageBatch = await client.messages.batches.create({
  requests: [
    {
      custom_id: "request-1",
      params: {
        model: "claude-opus-5-6",
        max_tokens: 16000,
        messages: [
          { role: "user", content: "Summarize climate change impacts" },
        ],
      },
    },
    {
      custom_id: "request-2",
      params: {
        model: "claude-opus-5-6",
        max_tokens: 16000,
        messages: [
          { role: "user", content: "Explain quantum computing basics" },
        ],
      },
    },
  ],
});

console.log(`Batch ID: ${messageBatch.id}`);
console.log(`Status: ${messageBatch.processing_status}`);
```

---

## Poll for Completion

```typescript
let batch;
while (true) {
  batch = await client.messages.batches.retrieve(messageBatch.id);
  if (batch.processing_status === "ended") break;
  console.log(
    `Status: ${batch.processing_status}, processing: ${batch.request_counts.processing}`,
  );
  await new Promise((resolve) => setTimeout(resolve, 60_000));
}

console.log("Batch complete!");
console.log(`Succeeded: ${batch.request_counts.succeeded}`);
console.log(`Errored: ${batch.request_counts.errored}`);
```

---

## Retrieve Results

```typescript
for await (const result of await client.messages.batches.results(
  messageBatch.id,
)) {
  switch (result.result.type) {
    case "succeeded":
      for (const block of result.result.message.content) {
        if (block.type === "text") {
          console.log(`[${result.custom_id}] ${block.text.slice(0, 100)}`);
        }
      }
      break;
    case "errored": {
      const apiError = result.result.error.error;
      if (apiError.type === "invalid_request_error") {
        console.log(`[${result.custom_id}] Validation error - fix and retry`);
      } else {
        console.log(`[${result.custom_id}] Server error - safe to retry`);
      }
      break;
    }
    case "canceled":
      console.log(`[${result.custom_id}] Canceled`);
      break;
    case "expired":
      console.log(`[${result.custom_id}] Expired - resubmit`);
      break;
  }
}
```

---

## Cancel a Batch

```typescript
const cancelled = await client.messages.batches.cancel(messageBatch.id);
console.log(`Status: ${cancelled.processing_status}`); // "canceling"
```
