# Files API - TypeScript

The Files API uploads files for use in Messages API requests. Reference files via `file_id` in content blocks, avoiding re-uploads across multiple API calls.

The Files API is out of beta: use `client.files` with no beta header. This needs SDK 0.119.0 or later. `shared/beta-header-migration.md` says how to move older code off `files-api-2025-04-14`.

## Key Facts

- Maximum file size: 500 MB
- Total storage: 1 TB per organization
- Files persist until deleted or until their optional expiry
- File operations (upload, list, delete) are free; content used in messages is billed as input tokens
- Not available on Amazon Bedrock or Google Vertex AI

---

## Upload a File

```typescript
import Anthropic, { toFile } from "@anthropic-ai/sdk";
import fs from "fs";

const client = new Anthropic();

const uploaded = await client.files.upload({
  file: await toFile(fs.createReadStream("report.pdf"), undefined, {
    type: "application/pdf",
  }),
});

console.log(`File ID: ${uploaded.id}`);
console.log(`Size: ${uploaded.size_bytes} bytes`);
```

### Set an Expiry

`expires_in_seconds` sets when a file expires: a whole number of seconds from 3,600 (1 hour) to 7,776,000 (90 days), counted from the upload. It can't be changed later.

```typescript
const temporary = await client.files.upload({
  file: await toFile(fs.createReadStream("report.pdf"), undefined, {
    type: "application/pdf",
  }),
  expires_in_seconds: 86400,
});
console.log(`Expires at: ${temporary.expires_at}`);
```

`expires_at` is `null` for a file with no expiry. Use `client.files` with no beta header, as here: requests that send `files-api-2025-04-14` get it back only when set. A message that references an expired file fails. Expiry isn't a guaranteed-deletion control: before relying on it for data handling, read File expiration in `https://platform.claude.com/docs/en/build-with-claude/files.md`.

---

## Use a File in Messages

### PDF / Text Document

```typescript
const response = await client.messages.create({
  model: "claude-opus-5-6",
  max_tokens: 16000,
  messages: [
    {
      role: "user",
      content: [
        { type: "text", text: "Summarize the key findings in this report." },
        {
          type: "document",
          source: { type: "file", file_id: uploaded.id },
          title: "Q4 Report",
          citations: { enabled: true },
        },
      ],
    },
  ],
});

for (const block of response.content) {
  if (block.type === "text") console.log(block.text);
}
```

---

## Manage Files

### List Files

```typescript
for await (const f of client.files.list()) {
  console.log(`${f.id}: ${f.filename} (${f.size_bytes} bytes)`);
}
```

### Get File Metadata

```typescript
const meta = await client.files.retrieveMetadata("file_011CNha8iCJcU1wXNR6q4V8w");
console.log(meta.filename, meta.size_bytes);
```

### Delete a File

```typescript
await client.files.delete("file_011CNha8iCJcU1wXNR6q4V8w");
```

### Download a File

```typescript
const response = await client.files.download("file_011CNha8iCJcU1wXNR6q4V8w");
const content = Buffer.from(await response.arrayBuffer());
await fs.promises.writeFile("output.txt", content);
```
