# Managed Agents - TypeScript

> **Bindings not shown here:** This README covers the most common managed-agents flows for TypeScript. If you need a class, method, namespace, field, or behavior that isn't shown, fetch the TypeScript SDK repo **or the relevant docs page** from `shared/live-sources.md` rather than guess. Do not extrapolate from cURL shapes or another language's SDK.

> **Agents are persistent - create once, reference by ID.** Store the agent ID returned by `agents.create` and pass it to every subsequent `sessions.create`; do not call `agents.create` in the request path. **Recommended:** define agents and environments as version-controlled files synced with `ant apply` - see `shared/anthropic-cli.md` (its live-docs URL is in `shared/live-sources.md`). The CLI owns the control plane (create/update); your code owns the data plane (sessions with the stored ID). The examples below show in-code creation for when you must provision programmatically; in production the create call belongs in setup, not in the request path.

## Installation

```bash
npm install @anthropic-ai/sdk
```

## Client Initialization

```typescript
import Anthropic from "@anthropic-ai/sdk";

// Default - resolves credentials from the environment:
// ANTHROPIC_API_KEY, or ANTHROPIC_AUTH_TOKEN, or an `ant auth login` profile.
// Prefer this for local dev; don't hardcode a key.
const client = new Anthropic();

// Explicit API key (only when you must inject a specific key)
const client = new Anthropic({ apiKey: "your-api-key" });
```

---

## Create an Environment

```typescript
const environment = await client.beta.environments.create(
  {
    name: "my-dev-env",
    config: {
      type: "cloud",
      networking: { type: "limited", allow_package_managers: true, allow_mcp_servers: true },
    },
  },
);
console.log(environment.id); // env_...
```

---

## Create an Agent (required first step)

> Warning: **A session needs an agent that already exists.** `model`/`system`/`tools` are set on the agent object; a session can override them for that session only, with the `agent_with_overrides` form of `agent` (`shared/managed-agents-core.md` § Override agent configuration for a session). Always start with `agents.create()` - the session takes `agent: agent.id` or `agent: { type: "agent", id: agent.id, version: agent.version }`.

### Minimal

The examples on this page turn both web tools off. Set `enabled` to true on `web_fetch` / `web_search` only when the job as described needs the web (a general-purpose or open-ended job stays off; tell the user how to switch it on) - see `shared/managed-agents-tools.md` § Agent Toolset. They also set the `auto` permission policy, under which a call can pause for your approval - the event loop under Stream Events answers it. When nobody is watching the run, answer `deny`; never answer `allow` to every paused call.

```typescript
// 1. Create the agent (reusable, versioned)
const agent = await client.beta.agents.create(
  {
    name: "Coding Assistant",
    model: "claude-opus-5-6",
    tools: [
      {
        type: "agent_toolset_20260401",
        default_config: { enabled: true, permission_policy: { type: "auto" } },
        configs: [
          { name: "web_fetch", enabled: false },
          { name: "web_search", enabled: false },
        ],
      },
    ],
  },
);

// 2. Start a session
const session = await client.beta.sessions.create(
  {
    agent: { type: "agent", id: agent.id, version: agent.version },
    environment_id: environment.id,
    async_tools: { type: "enabled" },
  },
);
console.log(session.id, session.status);
console.log(`Trace: https://platform.claude.com/workspaces/default/agents/sessions/${session.id}`); // swap 'default' for your workspace ID if the API key is not in the Default workspace
```

### With system prompt and custom tools

```typescript
const agent = await client.beta.agents.create(
  {
    name: "Code Reviewer",
    model: "claude-opus-5-6",
    system: "You are a senior code reviewer.",
    tools: [
      {
        type: "agent_toolset_20260401",
        default_config: { enabled: true, permission_policy: { type: "auto" } },
        configs: [
          { name: "web_fetch", enabled: false },
          { name: "web_search", enabled: false },
        ],
      },
      {
        type: "custom",
        name: "run_tests",
        description: "Run the test suite",
        input_schema: {
          type: "object",
          properties: {
            test_path: { type: "string", description: "Path to test file" },
          },
          required: ["test_path"],
        },
        permission_policy: { type: "auto" },
      },
    ],
  },
);

const session = await client.beta.sessions.create(
  {
    agent: { type: "agent", id: agent.id, version: agent.version },
    environment_id: environment.id,
    async_tools: { type: "enabled" },
    title: "Code review session",
    resources: [
      {
        type: "github_repository",
        url: "https://github.com/owner/repo",
        mount_path: "/workspace/repo",
        authorization_token: process.env.GITHUB_TOKEN,
        checkout: { type: "branch", name: "main" },
      },
    ],
  },
);
```

---

## Send a User Message

```typescript
await client.beta.sessions.events.send(
  session.id,
  {
    events: [
      {
        type: "user.message",
        content: [{ type: "text", text: "Review the auth module" }],
      },
    ],
  },
);
```

> Tip: **Stream-first:** Open the stream *before* sending the message. The stream only delivers events that occur after it opens. See [Steering Patterns](../../shared/managed-agents-events.md#steering-patterns).

---

## Define an Outcome (default kickoff for one deliverable)

When the session's job is one checkable deliverable - an artifact, a report, a PR - kick off with `user.define_outcome` instead of `user.message`: the harness grades each iteration against your rubric and the agent revises until it passes. Send one or the other, never both. See [Outcomes](../../shared/managed-agents-outcomes.md) for the event reference and rubric-writing guidance. The job below reads live prices, so its agent needs `web_search` and `web_fetch` set to `enabled: true`. Under the `limited` networking created above, those tools reach only the hosts in `allowed_hosts`, and with none listed they return no page or search result: list the sites the job reads there (a listed host is also open to the sandbox). When the sites can't be listed in advance, the other mode is `unrestricted`, which gives the whole sandbox full egress, not only the web tools: offer it to the user with that warning, do not choose it for them, and if they take it, keep secrets and sensitive files out of the sandbox (see [Environments](../../shared/managed-agents-environments.md)).

```typescript
const STARTER_RUBRIC = `# Report rubric - starter, tune the criteria
- Output is a single \`report.md\` in /mnt/session/outputs/
- Every claim cites a source URL
- Includes a summary table with one row per competitor
- Prices are current as of the run date and each row says where it was read from
- No placeholder text, TODOs, or empty sections remain
`;

await client.beta.sessions.events.send(
  session.id,
  {
    events: [
      {
        type: "user.define_outcome",
        description: "Write a competitor-pricing report as report.md",
        rubric: { type: "text", content: STARTER_RUBRIC },
        max_iterations: 5, // optional; default 3, max 20
      },
    ],
  },
);
```

---

## Stream Events (SSE)

A stream can fail, or end with no error before the turn is over, so reconnect until you read the status that ends the turn (`shared/managed-agents-client-patterns.md` Pattern 1).

```typescript
// Stream-first: open stream, then send while stream is live
const stream = await client.beta.sessions.events.stream(session.id);
await client.beta.sessions.events.send(session.id, {
  events: [{ type: "user.message", content: [{ type: "text", text: "..." }] }],
});

loop: for await (const event of stream) {
  switch (event.type) {
    case "agent.message":
      for (const block of event.content) {
        if (block.type === "text") {
          process.stdout.write(block.text);
        }
      }
      break;
    case "agent.custom_tool_use":
      // Custom tool invocation
      console.log(`\nCustom tool call: ${event.name}`);
      console.log(`Input: ${JSON.stringify(event.input)}`);
      // evaluated_permission decides whether you run it (full loop below)
      break;
    case "agent.tool_use":
    case "agent.mcp_tool_use":
      if (event.evaluated_permission === "ask") {
        // Paused for your decision (always_ask, or auto with no determination)
        await client.beta.sessions.events.send(session.id, {
          events: [
            {
              type: "user.tool_confirmation",
              tool_use_id: event.id,
              // you write approve(): ask a person or apply your own rule; deny when unattended
              result: (await approve(event)) ? "allow" : "deny",
            },
          ],
        });
      }
      break;
    case "session.status_idle":
      console.log("\n--- Agent idle ---");
      if (event.stop_reason.type !== "requires_action") break loop; // requires_action: waiting on you, keep streaming
      break;
    case "session.status_terminated":
      console.log("\n--- Session terminated ---");
      break loop;
  }
}
```

---

## Run Custom Tools with the Session Tool Runner

The SDK runs allowed custom tool calls for you, sends their results and reconnects. It doesn't send confirmations or show you the agent's messages, so run it beside your event loop. Here that is `followSession`, which you write from Stream Events above. It sends the `user.message` and must reconnect until the turn is over (`shared/managed-agents-client-patterns.md` Pattern 1), because the runner stops when it returns. **Extend its `ask` branch to `agent.custom_tool_use`**, and leave running the tool to the runner.

Use the latest SDK: an older runner can run a denied call. For its limits, and when to write the loop yourself, see `shared/managed-agents-tools.md` -> Custom Tools.

```typescript
import { betaZodTool } from "@anthropic-ai/sdk/helpers/beta/zod";
import { z } from "zod/v4";

const runTests = betaZodTool({
  name: "run_tests", // named as on the agent
  description: "Run the test suite",
  inputSchema: z.object({ test_path: z.string() }),
  run: async () => "All 42 tests passed.",
});

// maxIdleMs: 0 means no idle timeout.
const runner = client.beta.sessions.events.toolRunner(session.id, { tools: [runTests], maxIdleMs: 0 });
async function runTools() {
  for await (const call of runner) if (call.isError) console.error(`${call.name} failed`);
}
const stop = new AbortController(); // followSession passes the signal to its requests
try {
  await Promise.all([runTools(), followSession(stop.signal).finally(() => runner.abort())]);
} finally {
  stop.abort();
}
```

---

## Provide Custom Tool Result

```typescript
await client.beta.sessions.events.send(
  session.id,
  {
    events: [
      {
        type: "user.custom_tool_result",
        custom_tool_use_id: "sevt_abc123",
        content: [{ type: "text", text: "All 42 tests passed." }],
      },
    ],
  },
);
```

---

## Poll Events

```typescript
const events = await client.beta.sessions.events.list(
  session.id,
);
for (const event of events.data) {
  console.log(`${event.type}: ${event.id}`);
}
```

---

## Full Streaming Loop with Custom Tools

This example handles each custom tool call by its `evaluated_permission`. You write `callTool(name, input)` and `approvedByUser(name, input)`. Open the stream before you send the `user.message`.

```typescript
const stream = await client.beta.sessions.events.stream(session.id);

loop: for await (const event of stream) {
  switch (event.type) {
    case "agent.custom_tool_use":
      switch (event.evaluated_permission) {
        case "allow": {
          await client.beta.sessions.events.send(session.id, {
            events: [
              {
                type: "user.custom_tool_result",
                custom_tool_use_id: event.id,
                content: [{ type: "text", text: await callTool(event.name, event.input) }]
              }
            ]
          });
          break;
        }
        case "ask": {
          const approved = await approvedByUser(event.name, event.input);
          await client.beta.sessions.events.send(session.id, {
            events: [
              {
                type: "user.tool_confirmation",
                tool_use_id: event.id,
                result: approved ? "allow" : "deny"
              }
            ]
          });
          if (approved) {
            await client.beta.sessions.events.send(session.id, {
              events: [
                {
                  type: "user.custom_tool_result",
                  custom_tool_use_id: event.id,
                  content: [{ type: "text", text: await callTool(event.name, event.input) }]
                }
              ]
            });
          }
          break;
        }
      }
      // On deny, do nothing: the server answers the call itself.
      break;
    case "session.status_idle":
      if (event.stop_reason.type !== "requires_action") {
        break loop;
      }
      break;
  }
}
```

This example doesn't handle dropped streams or restarts, and it stops on a tool error or a failed send. If an interrupt closes a call before the tool starts, for example while someone is approving it, the tool still runs. The reference loop below handles all of these. For built-in and MCP tools, add the `ask` branch from Stream Events above.

---

## Reference: Custom Tool Loop

Start from this loop for a client that real users depend on, if a call can need approval or take over 325 seconds. It keeps each call's state from the session's own events, so it can reconnect or restart, answers calls side by side, and retries failed sends. It takes the first processed `user.tool_confirmation` for a call as the decision, whoever sent it, so another client or an earlier run of this process can approve, and an allow ends a prompt that is still open. A script that can use an API key, a Claude API access token or a self-hosted worker's cloud credentials can approve its own call this way, so keep those out of its reach (`shared/managed-agents-async-tools.md` -> Scripts can answer calls too). If you can't, record your user's answer before you send it, and run an `ask` call only if that record allows it. A tool that was running when the process died runs again, so make your tools safe to repeat.

Here `callTool` and `approvedByUser` also take an `AbortSignal`, and should stop when it aborts. The loop needs `@anthropic-ai/sdk` 1.19.0 or later, the first version with permission policies on custom tools. Send the `user.message` before you start the loop. When it starts, the loop reads the history, and ends at once if the last turn there is over.

```typescript
import { setTimeout as sleep } from "node:timers/promises";

const sessions = client.withOptions({ maxRetries: 10 }).beta.sessions;

type ToolCall =
  | Anthropic.Beta.Sessions.BetaManagedAgentsAgentCustomToolUseEvent
  | Anthropic.Beta.Sessions.BetaManagedAgentsAgentToolUseEvent
  | Anthropic.Beta.Sessions.BetaManagedAgentsAgentMCPToolUseEvent;

const seen = new Set<string>();
const calls = new Map<string, ToolCall>();
const states = new Map<string, string>();
const tasks = new Map<string, AbortController>();
let done = false;

async function send(
  event: Anthropic.Beta.Sessions.BetaManagedAgentsEventParams,
  signal: AbortSignal
) {
  while (true) {
    try {
      await sessions.events.send(session.id, { events: [event] }, { signal });
      return;
    } catch (error) {
      if (signal.aborted || !(error instanceof Anthropic.APIError)) throw error;
      const status = error.status ?? 500;
      if (status === 401 || status === 403) throw error;
      if (status < 500 && ![408, 409, 429].includes(status)) {
        // A retry can't change this answer. For example, the session was archived.
        console.log(`Send refused, so dropping it: ${error}`);
        return;
      }
      console.log(`Send failed, retrying in 10 seconds: ${error}`);
      await sleep(10_000, undefined, { signal });
    }
  }
}

async function confirm(call: ToolCall, signal: AbortSignal) {
  const approved = await approvedByUser(call.name, call.input, signal);
  await send(
    {
      type: "user.tool_confirmation",
      tool_use_id: call.id,
      result: approved ? "allow" : "deny"
    },
    signal
  );
}

async function run(call: ToolCall, signal: AbortSignal) {
  let text: string;
  let isError = false;
  try {
    text = await callTool(call.name, call.input, signal);
  } catch (error) {
    text = `Tool failed: ${error}`;
    isError = true;
  }
  await send(
    {
      type: "user.custom_tool_result",
      custom_tool_use_id: call.id,
      content: [{ type: "text", text: text || "(no output)" }],
      is_error: isError
    },
    signal
  );
}

function track(event: Anthropic.Beta.Sessions.BetaManagedAgentsStreamSessionEvents) {
  if (!("id" in event) || seen.has(event.id)) return;
  if (event.processed_at) {
    seen.add(event.id);
  } else if (event.type === "user.tool_confirmation") {
    // This confirmation is only queued, and the server can still drop it.
    return;
  }
  switch (event.type) {
    case "agent.custom_tool_use":
    case "agent.tool_use":
    case "agent.mcp_tool_use":
      calls.set(event.id, event);
      break;
    case "user.tool_confirmation":
      if (!states.has(event.tool_use_id)) states.set(event.tool_use_id, event.result);
      break;
    case "user.custom_tool_result":
      states.set(event.custom_tool_use_id, "closed");
      break;
    case "agent.tool_result":
      states.set(event.tool_use_id, "closed");
      break;
    case "agent.mcp_tool_result":
      states.set(event.mcp_tool_use_id, "closed");
      break;
    case "session.thread_status_idle":
      if (event.stop_reason.type !== "requires_action") dropThread(event.session_thread_id);
      break;
    case "session.thread_status_terminated":
      dropThread(event.session_thread_id);
      break;
    case "session.status_idle":
      done = event.stop_reason.type !== "requires_action";
      if (done) calls.clear();
      break;
    case "session.status_running":
    case "user.message":
    case "user.define_outcome":
      done = false;
      break;
    case "session.status_terminated":
    case "session.deleted":
      calls.clear();
      break;
  }
}

// When the server closes a subagent's call, this stream can show only the thread's status.
function dropThread(threadId: string) {
  for (const call of calls.values()) {
    if (call.session_thread_id === threadId) calls.delete(call.id);
  }
}

function nextStep(call: ToolCall) {
  const state = states.get(call.id) ?? call.evaluated_permission;
  if (state === "ask") return confirm;
  if (call.type !== "agent.custom_tool_use" || state === "deny" || state === "closed") return;
  if (state === "allow") return run;
  return () => Promise.reject(new Error(`Not running ${call.id}: its permission is ${state}`));
}

function updateTasks() {
  const steps = new Map<string, (signal: AbortSignal) => Promise<void>>();
  for (const call of calls.values()) {
    const step = nextStep(call);
    if (step) steps.set(`${step.name} ${call.id}`, (signal) => step(call, signal));
  }
  for (const [key, task] of tasks) {
    if (!steps.has(key)) task.abort();
  }
  for (const [key, start] of steps) {
    if (tasks.has(key)) continue;
    const task = new AbortController();
    tasks.set(key, task);
    start(task.signal).catch((error) => {
      if (task.signal.aborted) return;
      console.error(error);
      process.exit(1);
    });
  }
}

while (true) {
  let stream;
  try {
    // Open the stream before listing history, so no event falls between them.
    stream = await sessions.events.stream(session.id);
    if ((await sessions.retrieve(session.id)).status === "terminated") break;
    // Rebuild from the whole history, so nothing depends on what an earlier stream delivered.
    seen.clear();
    calls.clear();
    states.clear();
    done = false;
    for await (const event of sessions.events.list(session.id)) track(event);
    updateTasks();
    if (done) break;
    try {
      for await (const event of stream) {
        track(event);
        updateTasks();
        if (done) break;
      }
    } catch (error) {
      // Some runtimes raise their own error when an open stream times out, so every failure here reconnects.
      console.log(`Stream failed, reconnecting: ${error}`);
    }
  } catch (error) {
    if (!(error instanceof Anthropic.APIError)) throw error;
    const status = error.status ?? 500;
    if (status < 500 && ![408, 409, 429].includes(status)) throw error;
    console.log(`Connecting failed, retrying: ${error}`);
  } finally {
    stream?.controller.abort();
  }
  await sleep(1000);
}
for (const task of tasks.values()) task.abort();
```

---

## Upload a File

```typescript
import fs from "fs";

const file = await client.beta.files.upload({
  file: fs.createReadStream("data.csv"),
});

// Use in a session
const session = await client.beta.sessions.create(
  {
    agent: { type: "agent", id: agent.id, version: agent.version },
    environment_id: environment.id,
    async_tools: { type: "enabled" },
    resources: [{ type: "file", file_id: file.id, mount_path: "/data.csv" }],
  },
);
```

---

## List and Download Session Files

List files the agent wrote to `/mnt/session/outputs/` during a session, then download them.

```typescript
import fs from "fs";

const outDir = `session_files/${session.id}`;
fs.mkdirSync(outDir, { recursive: true });

// List files associated with a session
const files = await client.beta.files.list({
  scope_id: session.id,
  betas: ["managed-agents-2026-04-01"],
});
for (const f of files.data) {
  if (!f.downloadable) continue; // the list also holds the files you mounted
  const resp = await client.beta.files.download(f.id);
  const buffer = Buffer.from(await resp.arrayBuffer());
  // f.filename is untrusted, so don't use it as a path
  const outPath = `${outDir}/${f.id}`;
  fs.writeFileSync(outPath, buffer);
  console.log(`Saved ${f.filename} to ${outPath}`);
}
```

> Tip: There's a brief indexing lag (~1-3s) between `session.status_idle` and output files appearing in `files.list`. Retry once or twice if the list is empty.

---

## Session Management

```typescript
// Get session details
const session = await client.beta.sessions.retrieve("sesn_011CZxAbc123Def456");
console.log(session.status, session.usage);

// List sessions
const sessions = await client.beta.sessions.list();

// Delete a session
await client.beta.sessions.delete("sesn_011CZxAbc123Def456");

// Archive a session
await client.beta.sessions.archive("sesn_011CZxAbc123Def456");
```

---

## MCP Server Integration

```typescript
// Agent declares MCP server (no auth here - auth goes in a vault)
const agent = await client.beta.agents.create({
  name: "MCP Agent",
  model: "claude-opus-5-6",
  mcp_servers: [
    { type: "url", name: "my-tools", url: "https://my-mcp-server.example.com/sse" },
  ],
  tools: [
    {
      type: "agent_toolset_20260401",
      default_config: { enabled: true, permission_policy: { type: "auto" } },
      configs: [
        { name: "web_fetch", enabled: false },
        { name: "web_search", enabled: false },
      ],
    },
    { type: "mcp_toolset", mcp_server_name: "my-tools" },
  ],
});

// Session attaches vault(s) containing credentials for those MCP server URLs
const session = await client.beta.sessions.create({
  agent: agent.id,
  environment_id: environment.id,
  async_tools: { type: "enabled" },
  vault_ids: [vault.id],
});
```

See `shared/managed-agents-tools.md` §Vaults for creating vaults and adding credentials.
